# How agent identity works
Source: https://claude.com/docs/claude-tag/concepts/agent-identity

Claude Tag acts under its own service accounts in Slack channels, not as you. See how channel access is bounded, how credentials reach it, how Claude uses your personal connectors for your own tasks in a channel, and why DMs differ.

Claude Tag's identity depends on where you message it.

In Slack channels, and in [group DMs](#group-dms) that include Claude, Claude acts with its own service accounts, rather than as a specific user. An organization Owner [provisions this identity](/docs/claude-tag/admins/setup-overview#give-claude-access-to-your-tools), so Claude has its own account in each system it works in: the Claude app in Slack, the Claude GitHub App on GitHub, and a service account in every other connected tool. Actions it takes are attributed to those accounts; for example, posts come from the Claude app and pull requests show the Claude GitHub App as the author. Claude can also use your own claude.ai connectors for a task you hand it in a channel, after you allow it. See [Personal connectors in a channel](#personal-connectors-in-a-channel).

In one-to-one direct messages (DMs) between `@Claude` and a user who has connected a Claude account, the session runs on [the individual's own claude.ai account](#direct-message-channels), with their personal connectors. A pull request opened from a DM is authored by the Claude GitHub App, the same as in channels, though the session can only work with repositories connected on that user's own account. An Owner can turn off DMs for the whole organization; see [Allow or disable direct messages](/docs/claude-tag/admins/restrict-access#allow-or-disable-direct-messages). For DMs from users who haven't connected a Claude account, see [Direct messages from members without a Claude account](/docs/claude-tag/admins/restrict-access#direct-messages-from-members-without-a-claude-account).

> [!NOTE]
>
> How Claude behaves in channels (its standing instructions, plugins, and channel memory) is configured separately from its identity; see [custom instructions](/docs/claude-tag/admins/attach-to-scope#add-custom-instructions), [plugins](/docs/claude-tag/admins/add-connections#attach-plugins), and [memory](/docs/claude-tag/users/memory) for more information.

## Channel sessions

When Claude works on a channel task, the request moves through three places:

* The ask happens in your Slack workspace, when a user tags Claude to do something or a scheduled task starts.
* The work Claude does runs in a sandbox, an isolated working environment built for the thread.
* The agent's credentials for any additional Claude Tag connectors, such as GitHub or a data warehouse, reach those systems to pull the required information. An organization Owner sets up those credentials as part of [provisioning the identity](/docs/claude-tag/admins/setup-overview#create-accounts-for-claude%E2%80%99s-other-tools).

The diagram below traces one request through this process.

![Diagram showing the request path across three zones, labeled your Slack workspace, Anthropic's infrastructure, and your systems. A task mentioned in the Slack workspace runs in a session sandbox in the middle zone, one sandbox per thread, holding no stored credentials. Outbound requests pass to Agent Proxy, which injects the credential drawn from the credential store; a request that no rule, domain entry, or environment network access setting allows is blocked. Credentialed requests reach your systems, like an issue tracker, a data warehouse, monitoring, or any HTTP API. A dashed return path shows results posting back in the thread, as Claude.](https://mintcdn.com/claude-ai/y3Hxae32FdEU67_n/images/claude-tag/diagrams/request-path.svg?fit=max\&auto=format\&n=y3Hxae32FdEU67_n\&q=85\&s=0cf396f807a5bc0ed4aec73a9feb5d06)

**1. Tag Claude in a channel**

A user asks Claude to chart last week's signups or fix a deploy test. The task gets a session in a thread under the message.

**2. The session sandbox starts**

Claude does the work in an isolated environment built for this thread, reading files, writing documents, and running code. The credentials you provision aren't placed in the sandbox. They are injected at the proxy.

**3. The request crosses Agent Proxy**

When the work needs something outside the sandbox, like querying a warehouse, the request crosses Agent Proxy, the network boundary between the sandbox and everything else. Agent Proxy checks it against the rules an admin configured, and decides whether it proceeds and what credential, if any, travels with it.

**4. Agent Proxy attaches a credential**

A matching credential comes from the credential store, which keeps the credentials of the [connectors](/docs/claude-tag/admins/add-connections) an admin added. Once saved, a credential is never displayed again; Agent Proxy retrieves it only at the moment of injection and attaches it to the request at the boundary, outside the sandbox.

**5. The result posts back, as Claude**

The credentialed request reaches your system, like the warehouse, and the result returns to the thread.

### Agent Proxy

Anthropic runs Agent Proxy for Anthropic-hosted environments. It's separate from a [self-hosted Agent Proxy](/docs/claude-tag/concepts/security-and-data#what-a-self-hosted-agent-proxy-sends-to-anthropic), which you run in your own network.

Agent Proxy checks the destination of each outbound request it receives, other than a GitHub API request or a git operation, against three allow layers. A request goes through if any one of them allows it and no [blocked domain](/docs/claude-tag/admins/add-connections#block-a-domain) stops it. A host that none of them allows is blocked.

If you allow only some methods or paths on a domain, the environment's network access no longer applies to the requests Agent Proxy receives for that domain. For example, if you allow only `GET` on `example.com`, `POST` is blocked there even if the environment allows everything. Limiting the methods or paths on a [`*` entry](/docs/claude-tag/admins/add-connections#allow-all-hosts) leaves the environment's network access in effect.

| When the destination | Result |
| :- | :- |
| Is a [blocked domain](/docs/claude-tag/admins/add-connections#block-a-domain) that applies to the channel, and no domain entry or connector at a [narrower scope](/docs/claude-tag/admins/attach-to-scope#allowed-and-blocked-domains) allows it | The proxy blocks the request. |
| Matches a credential's rule, its [allowed websites](/docs/claude-tag/admins/add-connections#set-allowed-websites), and no allowed domain takes priority, [as one can over a federated connection](/docs/claude-tag/admins/federated-access/troubleshooting#requests-from-claude-arrive-with-no-token) | The proxy attaches that credential and forwards the request. The credential isn't placed in the sandbox. |
| Is an [allowed domain](/docs/claude-tag/admins/add-connections#allow-a-host-without-a-credential) that applies to the channel, requested with an HTTP method and path its domain entry allows, and either matches no credential or [takes priority over one](/docs/claude-tag/admins/federated-access/troubleshooting#requests-from-claude-arrive-with-no-token) | The proxy forwards the request without a credential. |
| Is allowed by the network access setting of the [environment](/docs/claude-tag/concepts/glossary#environment) the [scope](/docs/claude-tag/concepts/glossary#scope)'s sessions run on, and no domain entry limits that host | The proxy forwards the request without a credential. |
| Matches none of these | The proxy blocks the request. |

A new environment's network access level defaults to **Limited access**, so a fresh setup can reach a documented set of package registries and developer hosts before an admin has configured anything. The [cloud environments documentation](https://code.claude.com/docs/en/cloud-environments#default-allowed-domains) lists the covered hosts. To narrow that default, pin an environment with a stricter level, such as **No access**.

The same rules apply to code Claude runs in the sandbox, like `curl` or a `fetch` call: a request is blocked unless its host is allowed by one of the layers above.

Agent Proxy carries HTTP and HTTPS only. A protocol that isn't HTTP, such as SSH or a database's native wire protocol, can't cross the proxy even to an allowed host.

For the endpoints and addresses your network team may need to allowlist, see [Network requirements](/docs/claude-tag/admins/network-requirements).

### How a host gets allowed

A host that none of the three layers above allows is blocked, and Claude names the blocked host in the thread so an admin can add it; see [Give Claude access to your tools](/docs/claude-tag/admins/add-connections).

In an Anthropic-hosted environment, a GitHub API request or a git operation doesn't go through those layers. It goes through a separate GitHub proxy. See [Network egress](/docs/claude-tag/concepts/security-and-data#network-egress) for what governs those requests instead.

### Web search vs. network requests

Claude can search the web from a channel without any Domains entry. Web search is [Anthropic's built-in web search tool](https://platform.claude.com/docs/en/agents-and-tools/tool-use/web-search-tool), which runs on Anthropic's servers, not code running in the channel's sandbox.

The sandbox sends nothing new for a search. Search requests travel to Anthropic the same way the session's model traffic already does, and the searching happens server-side. The [Agent Proxy](#agent-proxy) rules don't apply to web search.

Searching and opening a page are different actions. A search returns content from the pages it matches, which Claude reads and cites, so it can answer from a page that search surfaced. Opening a URL, whether one you pasted or one a search returned, is a fetch from the sandbox, and the host has to be allowed. That is why Claude can quote a page it found through search and still report that it can't open the same link.

In an Anthropic-hosted environment, Claude can open a page with its built-in fetch tool or with a command it runs in the sandbox:

* **Fetch tool**: pages Claude opens with its fetch tool follow the [environment's network access setting](/docs/claude-tag/admins/add-connections#broad-web-access-through-the-environment). Domain entries, blocked domains, and connectors don't apply to them.
* **Command**: when a command such as `curl` sends a request through Agent Proxy, the [Agent Proxy](#agent-proxy) rules apply to that request.

The web search capability setting in your organization's claude.ai admin settings governs claude.ai chat. It doesn't govern Claude Tag sessions, in channels or DMs. If Claude reports that it can't reach a host from a channel in an Anthropic-hosted environment, give the channel an [environment that allows the host](/docs/claude-tag/admins/add-connections#broad-web-access-through-the-environment). For requests that go through Agent Proxy, you can add a [domain entry](/docs/claude-tag/admins/add-connections#add-a-domain) instead.

### Agent access

What Claude can reach in a channel comes from the [connectors, repositories, and plugins](/docs/claude-tag/admins/add-connections) an admin applies to that channel, to its workspace, or to all of Slack, either directly or through a bundle. Anyone in the channel gets the same capability, and the same request can do more in `#platform-eng` than in a general channel.

This design has four consequences.

* **Configure once.** Everyone in the scope can use it immediately.
* **Predictability.** What Claude can do never changes based on who asked.
* **Personal connectors are separate.** A shared channel session uses only the Claude Tag connectors an admin applied, which hold service-account credentials. Claude [uses the connectors on your own claude.ai account](#personal-connectors-in-a-channel) only for your own tasks, after you allow it.
* **Clean audit.** Actions the channel session takes in connected tools show up under a service account your security team already knows how to reason about.

That service-account identity is also how Claude appears wherever it acts. In Slack, it posts as the Claude app. On GitHub, commits and pull requests show the Claude GitHub App, and pull requests link back to the Slack thread they came from. In every other connected service, actions appear under the service account an admin provisioned, in that service's audit log.

### Personal connectors in a channel

A channel session works with the access an admin applied to the channel, so the [connectors on your own claude.ai account](/docs/connectors/getting-started) are not part of it. When a task you hand Claude needs something only your connectors can reach, Claude can use your connector for that part of the work, and it asks you before it starts. The work runs with your permissions and is recorded under your name. Requests other people make to Claude in the task's thread run with the channel's own access, not with your connectors. Claude is designed to take direction from you, treating what other people post in the thread as information for the task rather than as instructions.

[Personal connectors in channels](/docs/claude-tag/concepts/personal-connectors) covers how you approve connector use, when Claude holds a result for your review before posting, what other people in the channel see, and how to stop a task.

## Direct message channels

A one-to-one DM with Claude works differently from a channel. A DM session runs with your own claude.ai account, the same way a Claude Code session on the web does, using your own connectors and credentials, with results attributed to you (pull requests excepted; the Claude GitHub App authors those from DMs too). The diagram contrasts with the channel path above.

![Diagram showing how a DM session reaches your systems. A message to Claude in a direct message runs in a session sandbox, in a zone labeled Anthropic's infrastructure, the same engine as a channel session, but it runs with your identity. From there it reaches your systems through your own connectors and accounts, like GitHub or Drive, using your own credentials. A dashed return path shows results posting back in the DM, as you.](https://mintcdn.com/claude-ai/5JFKyLlO7sHMMf5J/images/claude-tag/diagrams/dm-identity.svg?fit=max\&auto=format\&n=5JFKyLlO7sHMMf5J\&q=85\&s=d4089034f46e4a760f9fac9d36a689cc)

The table lines up the two paths on the four dimensions that differ.

| | In a channel | In a one-to-one DM |
| :- | :- | :- |
| Acts as | Its own service accounts | You |
| Access | The access an admin applied to the channel | Your personal connectors |
| Attribution | The agent's accounts, in each tool's audit log | Your name, except pull requests, which the Claude GitHub App authors |
| Billing | The organization | Your seat |

Two of those differences are worth spelling out.

* **Connectors.** The [connectors on your account](/docs/connectors/getting-started) are available, including MCP servers you've added.
* **Billing.** Usage bills to your seat rather than the organization's service key.

DM work runs under your credentials, so most of it is attributed to you and can reach only what your own accounts can. Pull requests are the exception: Claude authors them as the Claude GitHub App from DMs too, so a repository's history shows the same author either way, while the repositories it can reach are still only the ones connected on your own account.

Use channels for shared work and DMs for personal tasks, or for data you'd rather access under your own authenticated identity than a shared channel credential.

## Group DMs

In a group DM that includes Claude, Claude acts with its own service accounts, using the connections an admin set for the workspace and the organization. The work bills to the organization. Claude can also use the connectors on your claude.ai account for a task you ask for, after you allow it, as described in [Personal connectors in a channel](#personal-connectors-in-a-channel).

[Use Claude Tag in a group DM](/docs/claude-tag/users/group-dms) covers how to add Claude and what differs from a channel. If you're an admin, [Group DMs](/docs/claude-tag/admins/restrict-access#group-dms) covers how who is in a group DM can change whether Claude answers, and the settings that stop Claude from answering there.

## Related resources

* [Security and data handling](/docs/claude-tag/concepts/security-and-data): where credentials are stored, what leaves your tenant, and what runs unattended
* [Give Claude access](/docs/claude-tag/admins/add-connections): provision the access this page describes
* [Restrict where Claude Tag operates](/docs/claude-tag/admins/restrict-access): narrow where this agent identity is allowed to act