# Data lifecycle and deletion
Source: https://claude.com/docs/claude-tag/concepts/data-lifecycle

What Claude Tag stores on Anthropic's side, how long session transcripts and memory are kept, and what disconnecting a workspace, uninstalling the app, deleting a Slack channel, removing a scope, or leaving the organization does to that data.

Claude Tag keeps a record of its work on Anthropic's side, separate from the messages in your Slack workspace. This page is for an Owner, a member who manages privacy settings, or a security reviewer who needs to know what that record contains, how long Anthropic keeps it, and which actions in Slack or in your Claude admin settings delete it. For each action, the tables below say what is deleted and whether Claude keeps responding, because the two don't always go together.

## What Anthropic stores

There are two copies of the work Claude does in Slack. The messages, canvases, files, bookmarks, and pins in Slack stay in Slack under your workspace's own retention settings. Anthropic doesn't remove them when Claude-side data is deleted, and can't once the app is uninstalled, so delete those in Slack. Sessions in a self-hosted environment can also leave files on your runners, as described in [How long data is kept](#how-long-data-is-kept). On Anthropic's side, Claude Tag stores the following for each paired workspace.

| What | What it contains |
| :- | :- |
| Session transcripts | The record of one thread's, channel's, or direct message's work. A transcript holds the messages Claude was shown in the conversation and who sent them, files attached there, earlier versions of messages that were later edited, what Claude retrieved while working (Slack search results, messages it read in channels it's in, and data from connected tools), and everything Claude said and did |
| Memory | The notes Claude saves for each channel, the workspace notes it saves from public channels, and separate notes for each direct-message conversation. See [What Claude Tag remembers](/docs/claude-tag/users/memory) |
| Routines | The scheduled and run-once tasks set up in channels or in direct messages, with their instructions and run history |
| Scopes and their settings | Each workspace and channel [scope](/docs/claude-tag/concepts/glossary#scope), with its custom instructions, version setting, and the bundles and access applied there |
| Bundles and connectors | The [bundles](/docs/claude-tag/concepts/glossary#bundle), connectors, and credentials set up for Claude Tag. They belong to your organization, not to a workspace |
| Account links | The link between each member's Slack account and their Claude account, and the tokens that link uses |
| Published artifacts | Pages a session published to claude.ai. See [Artifact visibility](/docs/claude-tag/concepts/security-and-data#artifact-visibility) |
| The app's installation credential | The token the Claude app uses to read and post in your Slack workspace |

Deleting or editing a message or file in Slack doesn't remove it from a transcript that already includes it. Messages from other people in the conversation, including guests, become part of the transcript the same way and are held as your organization's data.

For what Anthropic can keep when sessions use a [self-hosted Agent Proxy](/docs/claude-tag/concepts/security-and-data#what-a-self-hosted-agent-proxy-sends-to-anthropic), see [network events](#network-events-from-a-self-hosted-agent-proxy), [usage records](#usage-records-for-a-self-hosted-agent-proxy), and [other records](#other-records-anthropic-keeps-for-a-self-hosted-agent-proxy).

## How long data is kept

Routines that haven't ended, memory, scopes, and account links are kept until one of the actions on this page deletes them. Session transcripts are kept the same way, unless a retention period deletes them.

Claude Tag has its own retention setting, **Retention period for Claude Tag sessions**, in the **Data retention** section of [**Organization settings > Data and privacy**](https://claude.ai/admin-settings/data-privacy-controls). The setting requires the Enterprise plan. It's separate from the other retention periods in that section, and it can delete only Claude Tag sessions and sessions they start. See [Delete inactive sessions automatically](#delete-inactive-sessions-automatically).

After your organization sets a period of 30 days or more, the setting can delete sessions that have been inactive for longer than that period, with their transcripts. Some sessions are kept longer.

* **Included**: archived sessions, sessions that use a member's [personal connectors](/docs/claude-tag/concepts/personal-connectors), and ones that the actions on this page leave in place
* **Not deleted by this setting**: chats, projects, other sessions, memory, and the artifacts a session published

If a deleted session was still [following another channel](/docs/claude-tag/concepts/how-it-works#what-claude-can-do-in-other-channels), [subscribed to a pull request](/docs/claude-tag/users/proactivity#follow-a-pull-request), or [watching a published page](/docs/claude-tag/users/use-cases/create-artifacts#comment-on-the-page-to-ask-for-changes), that can stop without notice.

When the **Retention period for Claude Tag sessions** setting deletes a session that ran in a [self-hosted environment](https://code.claude.com/docs/en/self-hosted-environments), it deletes the copy that Anthropic stores.

* **Files on your runners**: the setting doesn't delete what a session left there, such as its local transcript, a copy of Claude's [memory](/docs/claude-tag/users/memory), uploaded files, and repository clones. Delete those files yourself, or start a runner with the [`--remove-session-state`](https://code.claude.com/docs/en/self-hosted-environments-reference#runner-cli-flags) flag to have it delete most of them when a session ends. The flag leaves the copy of memory and the repository clones that the runner reuses. The [actions that delete Claude-side data](#what-each-action-does-to-claude-side-data) leave these files too. To keep a later session from reading these files, give each session its own fresh container, as [Harden your deployment](https://code.claude.com/docs/en/self-hosted-environments-deploy#harden-your-deployment) describes.
* **Unpushed work**: if a runner still holds a session when the setting deletes it, the runner stops the session. As at the end of any session, it normally removes any local branch or working tree that it set up for that session alone. Unpushed work can be lost unless your [`post-session` hook](https://code.claude.com/docs/en/self-hosted-environments-configuration#post-session) saves it.

Your organization's custom data retention setting for chats, projects, and artifacts doesn't apply to Claude Tag transcripts or memory. It does apply to artifacts a Claude Tag session published, which follow the same retention rules as your organization's other shared artifacts. If your organization has another retention period that covers cloud sessions, that period can also delete Claude Tag sessions.

Sessions Claude stops using are archived, not deleted. That includes a thread's session after someone sends [`@Claude !restart`](/docs/claude-tag/users/commands#restart-a-stuck-or-wrong-context-session), a session that closed because the thread's first message was deleted, and the channel-level sessions Claude replaces after about an hour of quiet or about a day of age. An archived session keeps its full transcript until the channel's or workspace's data is deleted, until a retention period for sessions deletes the session, or until the session is [deleted through the Compliance API](#delete-a-session-through-the-compliance-api).

Apart from a retention period for sessions, letting a plan lapse, turning Claude Tag off, or no longer using it doesn't delete anything on its own. To delete a workspace's data when you stop using Claude Tag, [disconnect the workspace](/docs/claude-tag/admins/workspaces#revoke-a-pairing) or uninstall the app. On Enterprise Grid, an uninstall [doesn't always delete it](#actions-in-slack).

When an action in [the tables below](#what-each-action-does-to-claude-side-data) deletes data, deletion starts right away and completes in the background. After data is deleted, by one of those actions or by the **Retention period for Claude Tag sessions** setting, copies can remain in routine backups for a limited period before they age out.

### Delete inactive sessions automatically

On the Enterprise plan, your organization can have Claude Tag's thread, channel, and direct message [sessions](/docs/claude-tag/concepts/glossary#session) in Slack deleted after 30 to 36,500 days without activity, including sessions already past the period. You can't exempt a channel or person. Deleted sessions can't be recovered, and people aren't notified.

An Owner can set the period, and so can a member whose [custom role](https://claude.ai/admin-settings/roles) sets **Privacy** to **Can manage**. A member whose role sets **Privacy** to **Can view** can see the saved period.

Go to [**Organization settings > Data and privacy**](https://claude.ai/admin-settings/data-privacy-controls) and find the **Retention period for Claude Tag sessions** row in the **Data retention** section. Make one of these changes, click **Apply changes**, and then click **Confirm changes**:

* **Start**: select **Days** in the row's unit menu and enter the days
* **Change**: enter the new number of days
* **Stop**: select **Off** in the row's unit menu

Owners and [Claude Tag admins](/docs/claude-tag/admins/restrict-access#delegate-claude-tag-administration) can also see the saved period on the **Retention policy** row in [**Organization settings > Claude Tag**](https://claude.ai/admin-settings/claude-tag). That row's **Edit** button links to the row in **Data and privacy**. For a Claude Tag admin, the button works only if their role also includes **Privacy**: **Can view** opens the saved period, and **Can manage** lets them change it.

> [!NOTE]
>
> If an Owner sees neither the **Retention period for Claude Tag sessions** row nor the **Retention policy** row after finishing [setup](/docs/claude-tag/admins/setup-overview), your organization doesn't have access.

Deleting can start within an hour of saving and take up to 30 additional days, as described in [How long do you store my organization's data?](https://privacy.claude.com/en/articles/7996866-how-long-do-you-store-my-organization-s-data) Turning Claude Tag off doesn't stop it.

* **Activity**: a message, reaction, edit, or button click that reaches Claude, or work Claude does in the session. Viewing a session in Slack doesn't count. A separate session that Claude starts for part of a task counts only its own activity, so it can be deleted while its thread is still in use.
* **After a delete**: an old thread, or a channel with **Respond automatically** on, may need a mention before Claude responds again, as when it [stops reading a channel](/docs/claude-tag/users/when-claude-responds#when-claude-stops-reading-a-channel). Members may need to allow their [personal connectors](/docs/claude-tag/concepts/personal-connectors) in a channel again. A paused routine that ran in a deleted session may need to be set up again. Work that a session hasn't pushed from a self-hosted runner can be lost.
* **Not deleted**: Slack messages and files, memory, artifacts, [network events](/docs/claude-tag/admins/audit#what-the-activity-page-lists), routines, and the ongoing session of a routine that's on
* **Not covered**: the [earlier Claude in Slack](/docs/claude-tag/concepts/glossary#the-earlier-claude-in-slack), and one-to-one direct message sessions that a member starts while their Claude account is connected through another organization or a personal plan
* **Can stay past the period**: for example, sessions from early access, runs of older routines, and coding sessions that Claude starts on a member's own account from a direct message

## What each action does to Claude-side data

The first table covers actions taken in Slack, and the second covers actions taken in Claude. "Claude-side data" means the items listed under [What Anthropic stores](#what-anthropic-stores). If your organization has a [retention period](#how-long-data-is-kept), it can later delete sessions that these actions don't delete. For example, archiving a channel deletes nothing, but its sessions can be deleted once they've been inactive for longer than the period.

### Actions in Slack

| Action | Claude-side data | Does Claude keep responding? |
| :- | :- | :- |
| A Slack admin uninstalls the Claude app from a workspace | Deleted, the same as [disconnecting the workspace](#actions-in-claude), plus the app's installation credential for that workspace. Bundles, and routines members set up in one-to-one direct messages, stay. On Enterprise Grid, if the Grid is connected to Claude and an org-wide installation also includes the workspace, the data might not be deleted. To have it deleted, ask a Slack Org Owner or Org Admin to remove the workspace from the org-wide installation before you uninstall. To keep it, leave the workspace's own installation in place | No, unless the Grid is connected to Claude and an org-wide installation also includes the workspace |
| On Enterprise Grid, a Grid admin removes an org-wide installation of the app, from the whole grid or from one of its workspaces | Nothing is deleted. To delete the data, an Owner disconnects the grid, or a workspace that has its own pairing, in your Claude admin settings | No |
| A channel is deleted in Slack | Deleted: that channel's sessions and transcripts, including earlier sessions Claude had archived there, its channel memory, and its scope with the routines and artifacts that belong to it. Workspace notes Claude saved from a public channel aren't tied to the channel and stay until you delete them or disconnect the workspace, as does anything created under the workspace scope rather than the channel's own | Not applicable |
| A channel is archived in Slack | Nothing is deleted. Unarchiving the channel picks its memory, routines, and sessions back up | Not while the channel is archived |
| A public channel is made private | Nothing is deleted. Claude archives the channel's earlier sessions. The channel's notes stay with the channel, and workspace notes Claude saved from it while it was public stay shared; see [Channel and workspace memory](/docs/claude-tag/users/memory#channel-and-workspace-memory) | Yes |
| Someone removes Claude from a channel with `/remove @Claude` | Nothing is deleted. The channel's memory, routines, and past sessions stay on record, and re-adding Claude picks them back up. The channel's routines keep firing while Claude is out of the channel but can't post there | No |
| Someone edits a message Claude read | Claude receives the edit as a note, and the transcript keeps both the earlier and the edited text | Yes |
| Someone deletes a reply in a thread | Nothing is removed from the transcript, and Claude isn't notified | Yes |
| Someone deletes a thread's first message | Claude stops working in that thread. The session closes and is archived with its transcript, including the deleted message | No. Start a new thread to continue |
| Someone deletes a file they attached in a thread Claude worked in | The copy Claude took into the session stays with the session and its transcript | Yes |
| A member's Slack account is deactivated | Nothing is deleted. Their account link, direct-message conversations and notes, and their messages in channel transcripts stay. Channel routines they created keep running, and routines they set up in one-to-one direct messages keep running until they're removed from your Claude organization | Not to that member |

### Actions in Claude

| Action | Claude-side data | Does Claude keep responding? |
| :- | :- | :- |
| An Owner [disconnects a workspace](/docs/claude-tag/admins/workspaces#revoke-a-pairing) | Deleted: the workspace's sessions and transcripts, including members' direct-message conversations there; its channel, workspace, and direct-message memory; the routines set up in its channels and the artifacts published from them; its scopes with their instructions and bundle bindings; and members' account links. On Enterprise Grid, members' account links stay while another workspace in that Grid, or the Grid itself, is still connected to your organization. The Slack app and its installation credential stay so a workspace admin can pair again, and bundles, routines members set up in one-to-one direct messages, and what Claude posted in Slack stay too. Pairing the same workspace to the same organization again within a few minutes can cancel the deletion | Stops in channels immediately. One-to-one direct messages keep working on each member's own Claude account until the deletion removes that member's account link |
| An Owner disconnects an Enterprise Grid | The same as disconnecting a workspace, for every workspace in the grid that doesn't have its own workspace pairing, plus the app's installation credentials for those workspaces. Workspaces you paired individually stay connected and keep their data until you disconnect them. Until you've disconnected all of them, some data from the rest of the grid can stay too, such as members' account links, and the sessions, memory, and routines in channels shared across the grid's workspaces | Stops in the affected workspaces |
| An Owner removes a channel's scope with **Remove this scope** in the **⋯** menu of the channel's page | Deleted: the channel's sessions and transcripts recorded up to that moment, including threads still in progress, its memory, its routines, and the artifacts published from it. The Slack channel itself is unchanged | Yes, where the channel's workspace has its own setting on, or has no setting of its own and the **Slack** page's setting is on. Claude stays in the channel and, when tagged again, starts fresh under the access it inherits from the workspace. To stop it as well, first run `/remove @Claude` |
| An Owner or a Claude Tag admin turns off a workspace's **Enable Claude Tag in this workspace** switch, a channel's **Enable Claude Tag in this channel** switch, or **Respond in all channels** (or **Respond in channels**) on the **Slack** page, or an Owner turns off **Enable Claude Tag in Slack** for the organization or [direct messages](/docs/claude-tag/admins/restrict-access#allow-or-disable-direct-messages) | Nothing is deleted. Turning the setting back on resumes with the existing memory, routines, and sessions | No, where the setting is off |
| An Owner or a [Claude Tag admin](/docs/claude-tag/admins/restrict-access#delegate-claude-tag-administration) removes a place from a bundle's **Where it applies** list, or deletes a bundle | Removing a place removes the binding, and deleting a bundle deletes its credentials everywhere it applied. Memory, routines, and transcripts are unaffected | Yes, without that access |
| An Owner deletes entries from a scope's memory files, or someone in the channel tells Claude to forget an entry | The entry is removed from what Claude reads and from the memory files view. Earlier versions of the scope's memory remain stored with the scope until the scope's data is deleted | Yes |
| An Owner deletes a channel's routine from the [**Scheduled work** tab](/docs/claude-tag/admins/audit#what-the-activity-page-lists), or someone asks Claude to delete a routine in the channel or direct message where it was set up | The routine and the sessions it ran are deleted. Pausing a routine there, or disabling it from the channel, keeps it on record | Yes |
| A member selects **Disconnect** in the Claude app's **Home** tab in Slack | Removes the link between their Slack and Claude accounts and revokes the tokens Claude Tag held for them. Their earlier direct-message conversations and notes, and channel work they started, aren't deleted; those go with the workspace | In channels, yes. One-to-one direct messages and personal connectors stop working for that member until they reconnect |
| A member is removed from your Claude organization | Nothing is deleted. They lose access within minutes, and routines they set up in one-to-one direct messages are turned off. Their account link, direct-message conversations, and notes stay until the workspace is disconnected | Not to that member |
| A member deletes their own Claude account | On Team and Enterprise plans, deleting an individual account doesn't remove the Claude Tag data your organization holds about that member, including their direct-message conversations and notes and their account link. A member who wants the link and its tokens removed can select **Disconnect** in Slack before deleting their account | Not to that member |
| Your Claude organization is deleted | All Claude Tag data for every paired workspace is deleted as part of the organization deletion. The Slack app isn't uninstalled by this, and its installation credential remains until the app is uninstalled, so uninstall it from each workspace in Slack as well. Some records about a self-hosted Agent Proxy have no set expiry; see [usage records](#usage-records-for-a-self-hosted-agent-proxy) and [other records](#other-records-anthropic-keeps-for-a-self-hosted-agent-proxy) | No |
| Your organization adopts Zero Data Retention or another restricted compliance configuration after pairing | Nothing already stored is deleted. Disconnect each workspace to delete its data | No. Claude stops responding in Slack and new pairings are refused; see [Restricted compliance settings block Claude Tag](/docs/claude-tag/admins/troubleshooting#restricted-compliance-settings-block-claude-tag) |

## Direct messages

A direct-message conversation with Claude is stored the same way a channel thread is, as a session with a transcript, together with the notes Claude keeps for that conversation. Both are deleted with the workspace the member messaged Claude from, when that workspace is disconnected or the app is [uninstalled from it](#actions-in-slack), and when your Claude organization is deleted. They aren't deleted when the member selects **Disconnect** in Slack, when the member's Claude account is deleted on a Team or Enterprise plan, or when an Owner turns off direct messages.

Routines a member set up in a one-to-one direct message belong to that member's Claude account. The member can ask Claude in that direct message to delete one. They are turned off when the member is removed from your Claude organization, and disconnecting the workspace doesn't delete them.

When a member first opens a direct message with Claude, the welcome Claude writes, which suggests channels based on the member's recent public-channel activity, runs as a short session that is stored like any other.

## Network events from a self-hosted Agent Proxy

Network events are the entries in the **Network events** export on the [**Activity** page](/docs/claude-tag/admins/audit#what-the-activity-page-lists). For Claude Tag sessions and the sessions and routines they start, Anthropic can keep them, on a [best-effort basis](/docs/claude-tag/admins/audit#what-the-network-events-export-can-miss), for outbound requests Claude makes through [Agent Proxy](/docs/claude-tag/concepts/agent-identity#agent-proxy) and through a [self-hosted Agent Proxy](/docs/claude-tag/concepts/security-and-data#what-a-self-hosted-agent-proxy-sends-to-anthropic). Organizations with some compliance settings get none.

For a request that goes through a self-hosted Agent Proxy, Anthropic can keep a network event when it allows the request, and for most requests it refuses, with these contents:

* **Every event**: the host; for a [check](/docs/claude-tag/concepts/security-and-data#request-details-a-self-hosted-agent-proxy-sends-to-anthropic) on one request, its method and its path without the query string; Anthropic's decision and the reason for a refusal; the rule and credential that applied, including the credential's name; the time; and IDs for the session, its Slack threads, the members who posted in them, and the Claude accounts that own and started the session. It holds no headers.
* **A request the proxy forwards**: the event holds no response status and no body.
* **GitHub traffic the proxy relays to Anthropic**: the event also holds the response status and up to the first 4 KB of the request body and of the response body. Anthropic removes common secret patterns from those bodies, and the credential values it added from the response body, on a best-effort basis.

If your organization has a data retention period that applies to network events, Anthropic deletes each network event after that period or after 7 days, whichever is later. Otherwise, Anthropic can keep them until your organization is deleted. If you [delete a session through the Compliance API](#delete-a-session-through-the-compliance-api), Anthropic can delete its network events sooner. Other ways of deleting a session can leave them in place.

### Usage records for a self-hosted Agent Proxy

For a request that uses a credential saved in your organization's settings, including one that holds only a secret reference, Anthropic can also keep a usage record, separate from network events. It holds identifiers, such as the session's, the credential's, the member's account ID, and the Slack team, channel, and thread IDs, along with the credential's service type, Anthropic's decision, and a keyed hash of the host. It holds no path, headers, or body. Usage records don't follow your data retention period and have no set expiry.

### Other records Anthropic keeps for a self-hosted Agent Proxy

These records apply to claude.ai/code sessions as well as Claude Tag sessions:

* **Service logs**: Anthropic logs the proxy's calls, with details such as the time, status, user agent, the connecting network address, in some cases the destination, and organization, environment, session, and account IDs, and can keep a copy in its analytics systems.
* **Agent Proxy keys**: Anthropic keeps each key's label, creator, and dates, but not the key, until your organization is deleted, and keeps a record of each revoked key or token with no set expiry.
* **Other records**: Anthropic copies details of saved credentials, such as their allowed hosts, type, creator, and last use, but not the secret, to its analytics systems, and can keep records with identifiers for fetches, pushes, and pull requests through Anthropic-managed git, credential sign-in failures, and tokens it issues for model calls. Fetch and push records can include a hash of the repository name. Pull request records include the repository and branch names.

Service logs and the records of fetches, pushes, and pull requests don't follow your data retention period.

## Delete data or request deletion

The controls that delete Claude Tag data, from largest to smallest:

* **Disconnect a workspace or an Enterprise Grid** under **Connected workspaces** on the **Slack** page, which you open with the **Slack** row on the **Channels** tab under **Claude's access** at [`claude.ai/admin-settings/claude-tag`](https://claude.ai/admin-settings/claude-tag), or uninstall the app from the workspace in Slack. Deletes all of that workspace's data. On Enterprise Grid, an uninstall [doesn't always delete it](#actions-in-slack). See [Revoke a pairing](/docs/claude-tag/admins/workspaces#revoke-a-pairing)
* **Remove a channel's scope**: open the channel from the **Channels** tab under **Claude's access**, then select **Remove this scope** in the page's **⋯** menu, if the menu lists it. Deletes that channel's data recorded so far
* **Set a retention policy**, where your organization has the setting. Deletes inactive sessions. See [Delete inactive sessions automatically](#delete-inactive-sessions-automatically)
* **Delete memory files**: open the workspace's page from the **Channels** tab (or a channel's page, when that channel has memory of its own), choose **View memory files** from its **⋯** menu if the menu lists it, pick a file, then select **Delete**. Deleting requires the Owner role. You can also tell Claude in the channel to forget an entry. See [Check and correct what Claude Tag remembers](/docs/claude-tag/users/memory#check-and-correct-what-claude-tag-remembers)
* **Delete a routine**: an Owner deletes a channel's routine from the **Scheduled work** tab. You can also ask Claude to delete a routine in the channel or direct message where it was set up. See [Audit Claude Tag activity](/docs/claude-tag/admins/audit)

There is no control in Slack or in your Claude admin settings that deletes a single thread's transcript on its own. On the Enterprise plan with the Compliance API enabled, you can [delete a session through the API](#delete-a-session-through-the-compliance-api). For a deletion request these controls don't cover, contact your account team or [privacy@anthropic.com](mailto:privacy@anthropic.com).

Claude Tag session transcripts and memory aren't included in your organization's data exports. If your organization is on the Enterprise plan and has the [Compliance API](https://platform.claude.com/docs/en/api/compliance) enabled, you can list Claude Tag sessions and read their transcripts through the API.

### Delete a session through the Compliance API

On the Enterprise plan with the [Compliance API](https://platform.claude.com/docs/en/manage-claude/compliance-api-access) enabled, you can delete a Claude Tag session, with its transcript, by its ID. The endpoint that deletes sessions is in beta. The call needs a Compliance Access Key with the `delete:compliance_user_data` scope, which a primary owner or organization owner selects when [creating the key](https://platform.claude.com/docs/en/manage-claude/compliance-api-access). The same scope lets a key delete chats, files, projects, and code artifacts, so a key that already has it can delete Claude Tag sessions too.

A thread can have more than one session, for example after someone sends [`@Claude !restart`](/docs/claude-tag/users/commands#restart-a-stuck-or-wrong-context-session).

1. In the [list of remote sessions](https://platform.claude.com/docs/en/manage-claude/compliance-sessions#retrieve-remote-sessions), find the `id` of each session whose `slack` field has the thread's `channel_id` and `thread_id`, archived sessions included. For example, the thread that starts at `https://example.slack.com/archives/C0456EFGH/p1700000000000100` has the `channel_id` `C0456EFGH` and the `thread_id` `1700000000.000100`, which is the number after `p` with a period before its last six digits. A link to a reply has the `thread_id` as its `thread_ts` parameter.
2. In your terminal, send this request for each `id`, with the key in `ANTHROPIC_COMPLIANCE_ACCESS_KEY`:

   ```bash theme={null}
   curl --request DELETE "https://api.anthropic.com/v1/compliance/apps/sessions/remote/cse_01SdWvXyZaBcDeFgHjKmNp9Q" \
     --header "anthropic-version: 2026-10-21" \
     --header "x-api-key: $ANTHROPIC_COMPLIANCE_ACCESS_KEY"
   ```

   A `200` response confirms that the session is deleted, which can't be undone.

A session whose `slack` field doesn't name the thread can have worked there too. If `thread_id` is `null`, the session belongs to a whole channel or direct message. It can hold messages from the threads there and answer in them. To delete a thread's messages from it, delete that session too, which deletes its work in every thread.

Deleting a session has these effects:

* **Transcript**: the API stops returning the session and its transcript. Some data about the session stays.
* **Work in progress**: Claude stops the work it's doing in the session, and output that isn't saved yet is lost.
* **Slack**: messages and files in Slack stay. When someone mentions Claude in the thread, Claude starts a new session that reads the thread again, including Claude's earlier replies. To keep a message out of the new transcript, delete the message in Slack first.
* **Memory and artifacts**: the notes Claude saved and the artifacts the session published stay.
* **Routines**: a routine that runs in the session isn't deleted. It can continue in a new session, or be paused or turned off. Check a channel's routines in the [**Scheduled work** tab](/docs/claude-tag/admins/audit#what-the-activity-page-lists).
* **Self-hosted runners**: files that the session left on your runners stay, so delete those yourself. Work that the session hasn't pushed can be lost.

These responses don't confirm a deletion:

* **`404`**: the call deleted nothing, and the session can still exist. Check the ID, and that the key covers the session's organization.
* **`409`** with the error code `remote_session_not_deletable`: the API doesn't delete that session, such as one that isn't a Claude Tag session, and left it as it was. If the session was still starting, try again later. If your organization has [HIPAA readiness](https://platform.claude.com/docs/en/manage-claude/api-and-data-retention#hipaa-readiness) enabled, use a key that's restricted to that organization.
* **`503`**: the session might not be deleted. If the response's `x-should-retry` header is `true`, send the request again.

## Audit records for deletions

Disconnecting a workspace or an Enterprise Grid, and removing a channel's scope, are recorded in your organization's audit log, which you read through the [Compliance API](https://platform.claude.com/docs/en/api/compliance). Deletions that start in Slack, such as deleting a channel or uninstalling the app, aren't recorded there, and neither is a member's **Disconnect** in the **Home** tab. Sessions that the [**Retention period for Claude Tag sessions** setting](#delete-inactive-sessions-automatically) deletes aren't recorded there either.

A deletion through the Compliance API can appear in the same audit log as a [`ccr_session_deleted` activity](https://platform.claude.com/docs/en/manage-claude/compliance-activity-feed). If you don't find one, the session can still have been deleted.

## Related resources

* [Security and data handling](/docs/claude-tag/concepts/security-and-data): sandbox isolation, credential storage, and artifact visibility
* [Manage workspaces and versions](/docs/claude-tag/admins/workspaces#revoke-a-pairing): the Disconnect control and what it deletes
* [Restrict where Claude Tag operates](/docs/claude-tag/admins/restrict-access#quiet-or-remove-claude-tag): the ways to quiet or remove Claude, and which keep data
* [What Claude Tag remembers](/docs/claude-tag/users/memory): reading, correcting, and deleting memory
* [Audit Claude Tag activity](/docs/claude-tag/admins/audit): scheduled work, memory files, and network events