# Claude Tag for Claude Code users
Source: https://claude.com/docs/claude-tag/concepts/for-claude-code-users

Which parts of a Claude Code setup carry into Claude Tag, which move to admin settings, and how Slack threads map to sessions.

Claude Tag runs the same engine as Claude Code. When you tag `@Claude` in Slack with a task, a session starts in a sandbox that your organization configures, not on your machine. That sandbox is the same infrastructure that runs [Claude Code on the web](https://code.claude.com/docs/en/web-quickstart), described in [Compute and the sandbox](/docs/claude-tag/concepts/security-and-data#compute-and-the-sandbox).

If you use Claude Code on the web, a session works the way a web session does, from a fresh clone of your repository rather than from files on your machine. The `CLAUDE.md` files and skills you checked into that repository apply in the session as they do in a web session.

If you run Claude Code in your terminal, the settings on your own machine don't reach a session, because the session runs in the sandbox and can't read your machine. For most of those settings, an admin sets a channel-wide counterpart instead, and a few have no counterpart at all. This page shows what happens when a session starts, which admin settings replace your local ones, and how Slack threads map to sessions.

## What happens when a session starts

A session begins with a fresh sandbox and no repository checked out. Your repository's Claude Code configuration takes effect only after Claude clones the repository, which happens when your message names a repository that an admin has [granted to the channel](/docs/claude-tag/admins/configure-github#grant-repository-access).

| Step | What applies |
| :- | :- |
| You tag `@Claude` with a task | Your message is the task, and Claude starts work in a sandbox with no repository |
| Your message names a granted repository | Claude clones it into the sandbox |
| The clone completes | `CLAUDE.md`, `.claude/CLAUDE.md`, `.claude/rules/*.md`, and the skills in `.claude/skills/` [load into the session](/docs/claude-tag/admins/configure-github#what-loads-from-a-repository) |

[Hooks](https://code.claude.com/docs/en/hooks) in the repository's `.claude/settings.json` don't run in the session.

## Local settings versus admin settings

A session reads configuration from your repository, not from your machine. The `CLAUDE.md` files and skills you checked into the repository load when Claude clones it, as described in [What happens when a session starts](#what-happens-when-a-session-starts).

The settings on your machine never load into a session, because a session runs in the sandbox and can't read your machine. That includes your `~/.claude` directory, your personal `settings.json`, your shell environment, and the MCP servers you configured locally. They still apply when you run Claude Code in your terminal.

### Admin counterparts for local settings

The table shows what takes the place of each setting from your machine. Where a counterpart exists, an admin sets it for the whole channel.

| Claude Code setting on your machine | In Claude Tag |
| :- | :- |
| `/model` | An admin sets the [default model per channel](/docs/claude-tag/admins/customize#choose-the-model-for-a-scope), and you can [switch models in a thread](/docs/claude-tag/users/models) |
| `/fast` | Once an Owner [allows fast mode](/docs/claude-tag/admins/customize#allow-fast-mode), you [turn it on for one thread](/docs/claude-tag/users/models#run-a-thread-in-fast-mode) with `@Claude !fast` |
| Effort level | Not configurable. Sessions run at the model's default effort. |
| MCP servers in `.mcp.json` | Not loaded, even when `.mcp.json` is checked into the repository. A session reaches external services only through the [connections an admin set for the channel](/docs/claude-tag/admins/add-connections), and each connection holds that service's credentials. |
| Secrets and API keys in your environment | An admin provisions them as channel connections. Credentials are [added to requests at the network layer](/docs/claude-tag/concepts/agent-identity#agent-proxy), outside the sandbox. |
| Environment variables | An admin sets them on the [environment the channel's sessions run on](/docs/claude-tag/admins/customize#configure-the-environment-for-a-scope), and every session in the channel reads them. There is no per-person environment to customize. The values are readable in every session on the environment, so ask an admin to add secrets as connections instead. |
| A personal `settings.json` | Not loaded. |
| A setup script for your workspace | An admin sets a setup script on the [environment the channel's sessions run on](/docs/claude-tag/admins/customize#configure-the-environment-for-a-scope), and what it installs is in place when each session in the channel starts. For setup that belongs to one repository, use `CLAUDE.md` [install steps](/docs/claude-tag/admins/configure-github#install-project-dependencies) instead. |
| Permission prompts | Sessions run in auto mode, where Claude's permission checker reviews each action and can stop it. An admin pre-approves routine actions with [auto mode allow rules](/docs/claude-tag/admins/customize#auto-mode-allow-rules) instead of you approving in the moment. |

To change what a session can reach for everyone, ask an admin to [add a connection](/docs/claude-tag/admins/add-connections). The change applies to every session in the channel.

## How Slack threads map to sessions

You start a session by tagging `@Claude` in a thread with a task, and that session gets its own sandbox. Each reply in the same thread continues the session, so there is no `--continue` or `/resume` to run, and a session stays attached to the thread it started in. See [the lifecycle of a request](/docs/claude-tag/concepts/how-it-works#lifecycle-of-a-request) for what happens between replies.

Each thread is its own session with its own sandbox, so run parallel tasks in separate threads the way you would in separate terminal tabs. The sandbox is released after a quiet period, but the conversation stays in the thread, and a later reply continues the session, for [as long as the session is kept](/docs/claude-tag/concepts/data-lifecycle#how-long-data-is-kept). See [what survives between replies](/docs/claude-tag/concepts/how-it-works#what-survives-between-replies).

## Whose credentials a session uses

Claude Code acts with your credentials. What a session acts with depends on whether you tag Claude in a channel or in a direct message.

### In a channel

In a channel, Claude acts with credentials of its own, service accounts that [an admin provisions](/docs/claude-tag/concepts/agent-identity#channel-sessions). A pull request comes from the Claude GitHub App rather than from you, and a query against a connected service runs with the channel's credentials no matter who asked. For your own requests, Claude can also [use the connectors on your claude.ai account](/docs/claude-tag/concepts/personal-connectors) in the channel, after you allow it.

### In a direct message

A [one-to-one direct message](/docs/claude-tag/concepts/agent-identity#direct-message-channels) runs on your own claude.ai account, with the connectors you added to that account rather than the connections an admin set for the channel, so a DM is the closest match to a Claude Code session on your own credentials.

## Steer a session in the thread

Where you would interrupt Claude Code and edit a file or reprompt, [reply in the thread](/docs/claude-tag/concepts/how-it-works#reply-in-the-thread-to-steer). Corrections and added constraints land as messages, and Claude folds them into the running task.

### Keep instructions in channel memory

For instructions that should persist beyond one thread, use channel memory, the instructions Claude keeps for one channel and reads in every session there. Keep repository conventions in `CLAUDE.md`. Put channel conventions in memory by telling Claude to remember them:

```text theme={null}
@Claude remember for this channel: reports go out as tables
```

See [What Claude remembers](/docs/claude-tag/users/memory) for how memory is scoped and how to correct it.

## Claude Tag versus a bot you build on the API

A Slack bot you build on the Claude API is software your team writes and hosts. It calls the API with your key, holds its own Slack tokens, and has the tools and memory you code into it.

Claude Tag is Anthropic's hosted Slack app. It takes care of the parts you would otherwise build.

* **Hosting.** Each thread gets a Claude Code session in a sandbox Anthropic runs, or in the [environment](/docs/claude-tag/concepts/glossary#environment) your organization pins, under an [agent identity](/docs/claude-tag/concepts/agent-identity) of its own.
* **Credentials.** An admin gives Claude [connections](/docs/claude-tag/admins/add-connections) to your tools, and [Agent Proxy](/docs/claude-tag/concepts/agent-identity#agent-proxy) attaches the credentials at the network boundary, outside the sandbox.
* **Customization.** [Custom instructions](/docs/claude-tag/admins/attach-to-scope#add-custom-instructions), [channel memory](/docs/claude-tag/users/memory), and [routines](/docs/claude-tag/users/proactivity) are built in.
* **Governance and billing.** [Access controls](/docs/claude-tag/admins/restrict-access) and spend limits are set in claude.ai admin settings, and usage is [billed to the organization's usage balance](/docs/claude-tag/overview#billing-and-spend-limits).

## Related resources

* [How Claude Tag works](/docs/claude-tag/concepts/how-it-works): the session model this page maps your setup onto
* [How agent identity works](/docs/claude-tag/concepts/agent-identity): why a channel uses the agent's access and a one-to-one DM uses yours
* [Claude Tag settings map](/docs/claude-tag/concepts/settings-map): where each setting your organization owns is set
* [Configure GitHub access](/docs/claude-tag/admins/configure-github): what loads from a repository and how installs work in the sandbox