# Glossary
Source: https://claude.com/docs/claude-tag/concepts/glossary

Claude Tag terms defined in one place, including agent identity, bundle, connector, personal connector, scope, Agent Proxy, routine, and session.

## Agent identity

The service accounts Claude acts with: the Claude app in Slack, the Claude GitHub App on code, and the credentials an admin provisions for every other tool. See [How agent identity works](/docs/claude-tag/concepts/agent-identity).

## Agent Proxy

The network layer that injects credentials into Claude's outbound requests. Agent Proxy adds the credential at the network boundary, outside the sandbox, when a request matches the rules an admin set. Anthropic runs Agent Proxy for Anthropic-hosted environments. It's separate from a [self-hosted Agent Proxy](#self-hosted-agent-proxy), which you run in your own network. See [How agent identity works](/docs/claude-tag/concepts/agent-identity#agent-proxy).

## Bundle

A named set of connectors, repositories, [allowed domains](/docs/claude-tag/admins/add-connections#add-a-domain), plugins, and instructions that Claude uses for one kind of work, such as support triage. An Owner or a [Claude Tag admin](#claude-tag-admin) creates bundles on the **Bundles** tab under **Claude's access** at [`claude.ai/admin-settings/claude-tag`](https://claude.ai/admin-settings/claude-tag), then adds the places where each one applies: all of Slack, a workspace, or a channel. One bundle can apply in many places, and an Owner can also apply one to every channel whose name matches a pattern. See [Give Claude access](/docs/claude-tag/admins/add-connections).

## Channel manager

A member of your Claude organization named to set up specific channels. For each channel assigned to them, a channel manager sets the default model, adds repositories their own GitHub account is an admin of, and manages credentials and plugins in the channel's own bundle, without holding the Owner role. See [Delegate channel setup to channel managers](/docs/claude-tag/admins/restrict-access#delegate-channel-setup-to-channel-managers).

## Channel memory

Facts Claude retains while working in a channel, including facts you told it to remember and notes it writes itself. Each channel keeps its own entries. From a public channel Claude can also save workspace notes, which it reads in every channel in the workspace. See [What Claude Tag remembers](/docs/claude-tag/users/memory).

## Claude Tag admin

A member of your Claude organization whose custom role includes the **Claude Tag Admin** permission, available on the Enterprise plan. A Claude Tag admin manages [bundles](#bundle), chooses where they apply, and edits workspace and channel settings, without holding the Owner role. A Claude Tag admin whose role also sets **Identity & Access** to **Can manage** can add and remove [channel managers](#channel-manager). See [Delegate Claude Tag administration](/docs/claude-tag/admins/restrict-access#delegate-claude-tag-administration).

## The earlier Claude in Slack

Claude Tag is the second generation of the Claude app in Slack:

| | Legacy (the earlier Claude in Slack) | New (Claude Tag) |
| :- | :- | :- |
| Identity | Each user links their own claude.ai account | One agent identity with org-level service credentials |
| Sessions | Spawned per request | One persistent session per thread, shared |
| Memory | None | Per-channel memory, plus workspace notes shared from public channels |
| Proactive work | None | Routines and channel watching |

The earlier generation is retired. A mention in a channel that's still set to **Legacy (disabled)** gets [a notice or no reply](/docs/claude-tag/admins/restrict-access#migrate-from-the-earlier-claude-in-slack). An admin can move the channel off Legacy by opening its page under [**Claude's access > Channels**](https://claude.ai/admin-settings/claude-tag?access=channels) and setting **Claude Tag version** to **New** on its **Advanced** tab. See [Migrate from the earlier Claude in Slack](/docs/claude-tag/admins/migrate-from-earlier).

## Connector

A service Claude Tag reaches with a credential of its own. An Owner or a [Claude Tag admin](#claude-tag-admin) adds connectors on the **Claude's connectors** tab under **Claude's access**, and each connector holds one or more credentials, such as an API key for the service, that belong to the agent identity rather than to any user. To add a connector and choose where its credentials apply, see [Add a connector](/docs/claude-tag/admins/add-connections#add-a-connection). The [federated access](/docs/claude-tag/admins/federated-access/overview) pages and their console screens say **connection** for a gateway, cloud role, or authorization server Claude reaches with a token instead of a stored key.

A channel session uses the Claude Tag connectors that apply to its channel. Claude can also [use your personal connectors there](/docs/claude-tag/concepts/personal-connectors) for your own tasks, after you allow it. A one-to-one DM uses your own account instead, as [how DMs work in this model](/docs/claude-tag/concepts/agent-identity#direct-message-channels) describes.

## Environment

The sandboxed compute configuration a session runs in, including its network access setting. Environments you set for channels must be scoped to the organization, not to an individual account.

## Personal connector

A tool you add to your own claude.ai account, like Gmail, Google Drive, or a custom MCP server, listed under [Customize > Connectors](https://claude.ai/customize/connectors). Personal connectors apply in your one-to-one DMs with Claude. Claude can also [use them in a channel](/docs/claude-tag/concepts/personal-connectors) for your own tasks, after you allow it. For the connectors an admin adds for Claude Tag, see [Connector](#connection).

## Plugin

A package of skills that teaches Claude how to use a specific tool or follow a specific process. An Owner or a [Claude Tag admin](#claude-tag-admin) adds a plugin to a bundle, or to all of Slack, a workspace, or a channel directly. Anthropic provides plugins for common tools; you can add your own. See [Attach plugins](/docs/claude-tag/admins/add-connections#attach-plugins).

## Routine

A scheduled or run-once task Claude runs on its own, such as a daily digest or a channel watch. Anyone in a channel can ask Claude to set one up, list what's scheduled, or disable one. Routines run with the channel's access, not the creator's.

Claude Code has a separate feature, [cloud scheduled tasks](https://code.claude.com/docs/en/routines), formerly named routines. Cloud scheduled tasks run under an individual user's account; Claude Tag routines run under the agent identity.

## Rule

The match conditions Agent Proxy checks against each outbound request. Each credential has a rule that decides which requests it can be attached to. A request that nothing allows (no rule, no domain entry, no [environment](#environment) network access setting) is blocked. See [Agent Proxy](/docs/claude-tag/concepts/agent-identity#agent-proxy).

## Scope

One of three levels Claude's settings can target: all of Slack (the **Slack** page, the organization-wide root), one Slack workspace, or one channel (public or private). Scopes inherit downward, so a channel gets its workspace's settings plus any of its own. In Claude Tag admin settings, all of Slack, each workspace, and each channel have their own pages, which you open from the **Channels** tab under **Claude's access**. An Owner or a [Claude Tag admin](#claude-tag-admin) adds [bundles](#bundle), connectors, plugins, and instructions there. See [Attach the bundle to a scope](/docs/claude-tag/admins/attach-to-scope).

## Self-hosted Agent Proxy

A proxy you run in your own network to carry the outbound traffic of sessions in a [self-hosted environment](https://code.claude.com/docs/en/self-hosted-environments). It's separate from [Agent Proxy](#agent-proxy), which Anthropic runs for Anthropic-hosted environments. See [What a self-hosted Agent Proxy sends to Anthropic](/docs/claude-tag/concepts/security-and-data#what-a-self-hosted-agent-proxy-sends-to-anthropic) and [Self-hosted Agent Proxy](https://code.claude.com/docs/en/self-hosted-agent-proxy).

## Session

The unit of work behind one conversation. Each Slack thread binds to one persistent session, and anyone in the channel can continue it by replying in the thread. A channel where Claude works at the top level, outside threads, also carries one session for the channel itself, separate from every thread's. See [How Claude Tag works](/docs/claude-tag/concepts/how-it-works) and [Restart a stuck or wrong-context session](/docs/claude-tag/users/commands#restart-a-stuck-or-wrong-context-session).

## Related resources

* [How Claude Tag works](/docs/claude-tag/concepts/how-it-works): the scope, channel, and thread model in action
* [How agent identity works](/docs/claude-tag/concepts/agent-identity): how connectors, scopes, and Agent Proxy fit together when Claude runs a task
* [Set up Claude Tag](/docs/claude-tag/admins/setup-overview): where bundles and connectors get set up in Claude Tag admin settings