# How Claude Tag works
Source: https://claude.com/docs/claude-tag/concepts/how-it-works

Each Claude Tag thread in Slack runs a working session in a sandbox. See how progress shows in the thread, how to steer mid-task, what survives between turns, and how memory is scoped.

[Claude Tag](https://claude.com/product/tag) is Claude, working inside your team's Slack channels. An organization Owner gives it its own accounts to the tools your team uses, so it arrives already able to act, and anyone in a channel can tag it into a problem without setting anything up.

When someone tags Claude in at a channel's top level, the channel's own [session](/docs/claude-tag/concepts/glossary#session) picks the message up. A task that needs investigation, tools, or a longer exchange gets a working session in a thread under the message, and that thread binds to its own session from then on. Claude works through the task and posts the result back into the conversation. The work runs in an ephemeral cloud sandbox, not on your local machine.

This page covers:

* [Walk through a session](#walk-through-a-claude-tag-session): an annotated example thread showing one task end to end
* [Starting a session](#start-a-session), [tracking progress](#track-claude%E2%80%99s-progress), and [steering mid-thread](#reply-in-the-thread-to-steer): what to type, what to watch, and who can redirect
* [Team channels and personal DMs](#team-channels-and-personal-dms): which surface to use, and how access differs between them
* [Key concepts](#key-concepts): agent identity, scheduling, and memory defined
* [Lifecycle of a request](#lifecycle-of-a-request): the five-step loop, [the checklist](#how-the-checklist-updates), [per-channel access](#channel-access), [other channels](#what-claude-can-do-in-other-channels), and [scheduled tasks](#one-off-and-scheduled-tasks)
* [Session context and memory](#session-context-and-memory): what Claude reads, what survives idle, and what carries across channels

## Walk through a Claude Tag session

The thread below is one task end to end in Slack: Jordan tags @Claude into `#launch-week` with a question, a colleague steers mid-thread, and the answer lands in the channel.

\# launch-week
19 members



Jordan9:02 AM\@Claude where are we on launch prep? Pull together what's still open from this channel.

![](https://mintcdn.com/claude-ai/5JFKyLlO7sHMMf5J/images/claude-tag/logo/clay-spark.svg?fit=max\&auto=format\&n=5JFKyLlO7sHMMf5J\&q=85\&s=032101c39ca3b1af9f72fc4af8e60d12)

ClaudeAPP9:02 AMOn it. I'll go through this channel's open threads and the launch plan.

Done: Read 14 open threads
Done: Cross-checked the launch plan in Drive
Done: Listed who each item is waiting on
Done: Drafted the status summary



Sam9:06 AMfold in the vendor quotes from last week's thread too

![](https://mintcdn.com/claude-ai/5JFKyLlO7sHMMf5J/images/claude-tag/logo/clay-spark.svg?fit=max\&auto=format\&n=5JFKyLlO7sHMMf5J\&q=85\&s=032101c39ca3b1af9f72fc4af8e60d12)

ClaudeAPP9:08 AMDone. Full status below: eight items closed, three open. The venue contract is the oldest, waiting on legal since the 2nd.

Each of the five moments in that thread shows a piece of how Claude Tag works:

1. **Jordan handed Claude a problem, not a prompt.** Typing `@Claude` in a message that asks for something is what starts a working session.
2. **Claude acknowledged, then went quiet.** The working indicator and the checklist are the progress surface; the silence between 9:02 and 9:06 was the work happening. [How the checklist updates](#how-the-checklist-updates)
3. **Sam steered Claude without `@`-mentioning it again.** Once a session is active in a thread, it belongs to everyone there. [Reply in the thread to steer](#reply-in-the-thread-to-steer)
4. **The work ran somewhere real, with the channel's tools.** Reading fourteen threads happened in a sandbox built for this thread, and the launch plan came through this channel's Drive connection. What a session can reach is set per channel. [Channel access](#channel-access)
5. **The result is in the thread.** The whole channel can see it, use it, and build on it. [What survives between replies](#what-survives-between-replies)

The rest of this page takes each piece apart.

### Start a session

To start a session, type `@Claude` in a Slack message and say what you need in that same message (a question to answer, a task to run, a problem to dig into). Jordan's "`@Claude` where are we on launch prep?" is the whole move. Anyone in the channel can do it.

### Track Claude's progress

Once your message sends, a working indicator at the bottom of the thread means Claude picked it up. In a channel thread the indicator carries a **Stop** button; in a DM it reads "is thinking…". What happens next depends on the size of the ask. Questions and one-off requests get a direct reply. A longer task, like Jordan's, gets a checklist instead. [How the checklist updates](#how-the-checklist-updates) covers how it works and how to read one while it runs.

While a session runs, check in by replying in the same thread. Asking "how's it going?" in the thread is enough; it reads new replies as it works.

### Reply in the thread to steer

Anyone in the channel can steer a running session by replying in its thread, not just the person who started it. That is what Sam did in the walkthrough. Without re-mentioning `@Claude` or starting over, he replied in Jordan's thread, and the session folded his instruction into work already in progress. Add context, redirect the approach, or pick up the result later; a colleague's thread is yours to continue.

To stop Claude partway through a reply in a channel thread, select **Stop** on the working indicator at the bottom of the thread. Claude stops what it was doing and keeps the session, so the thread's context isn't lost, then posts a line naming who stopped it. Mention `@Claude` in the thread to have it pick up again or to give it a different instruction. A DM has no **Stop** button.

Editing or deleting an earlier message doesn't steer the session the way a reply does:

* **Editing a message**: Claude receives a note each time you edit, showing what the message said before the edit and what it says now. Both versions become part of the session's transcript, so editing a message doesn't remove the earlier text from what Anthropic stores. An edit doesn't start a new task or re-address Claude, even if you add `@Claude` to it.
* **Deleting a reply**: Claude gets no notification and keeps the version it already read. Deleting the reply in Slack doesn't remove it from the session's transcript.
* **Deleting the thread's first message**: Claude stops working in that thread and the session closes, whether or not the thread has replies. Anything Claude already pushed or posted persists, per [what survives between replies](#what-survives-between-replies), and you start a new thread to pick the task back up. Closing the session archives it rather than deleting it, so its transcript, including the message you deleted, stays with the channel's Claude data until that data is [deleted](/docs/claude-tag/admins/workspaces#revoke-a-pairing).
* **Correcting course**: Claude responds to replies; edits reach it only as notes, and a deleted reply not at all. Say the change in a new reply; the reply is also how you walk back a message it already read.

## Team channels and personal DMs

Where you message Claude determines whose tools and accounts it uses. In a channel, it acts with the connections an organization admin set for that channel, and the work is attributed to its own accounts. In a one-to-one DM, the same engine runs with your own claude.ai connectors, and the work is attributed to you, except pull requests, which the Claude GitHub App authors from DMs as well.

| Working in… | Access | Attribution | Best for |
| :- | :- | :- | :- |
| A channel | The channel's connections, set by an admin | The agent's own accounts | Shared work the team should see |
| A group DM | The connections an admin set for the workspace and the organization | The agent's own accounts | Shared work among a few people, without a channel |
| A one-to-one DM | Your own claude.ai connectors | You | Personal tasks using your own data |

The Access column is about external systems. A channel session reaches what the channel was granted, and a one-to-one DM session reaches what your own account is connected to.

Everything below describes channel sessions, where most of the model lives. For one-to-one DMs, see [direct message channels](/docs/claude-tag/concepts/agent-identity#direct-message-channels). For group DMs, see [Use Claude Tag in a group DM](/docs/claude-tag/users/group-dms). For choosing where to ask, see [pick the right surface](/docs/claude-tag/users/good-habits#pick-the-right-surface).

## How Claude Tag differs from Cowork and Claude Code

Anthropic offers several ways to work with Claude on real tasks; they reach the same kinds of systems but through different mechanisms.

| | Claude Tag | Cowork | Claude Code |
| :- | :- | :- | :- |
| Where | Slack channels | claude.ai chat | Your terminal or IDE |
| Whose access | The team's: service-account credentials an admin sets per channel, plus your [personal connectors](/docs/claude-tag/concepts/personal-connectors) for your own tasks, with your approval | Yours: your personal OAuth connectors | Yours: your local credentials and filesystem |
| Who sees the work | Everyone in the channel | Just you | Just you |
| Best for | Shared work the team should see and steer | Personal research and drafting | Hands-on coding in your own checkout |

Claude Tag connectors authenticate the agent itself with service accounts, not any person. Personal connectors apply in a one-to-one Claude Tag DM, which runs on your own claude.ai account. Claude can also [use them in a channel](/docs/claude-tag/concepts/personal-connectors) for your own tasks, after you allow it.

## Key concepts

Three ideas recur across this page and the rest of these docs.

* **Agent identity**: in channels, Claude acts under its own service accounts that an admin provisions, not as the person who asked. What it can reach is set per channel, so everyone in a channel works with the same access. Claude can also [use your personal connectors](/docs/claude-tag/concepts/personal-connectors) there for your own tasks, after you allow it. See [How agent identity works](/docs/claude-tag/concepts/agent-identity).
* **Scheduling and long-running work**: a task can run on a schedule, follow a pull request and act when it changes, or keep going across many turns in one thread. The same channel access applies whether a person or a schedule started it. See [Set up routines](/docs/claude-tag/users/proactivity).
* **Memory**: Claude keeps notes for each channel, and the workspace notes it saves from public channels are read in every channel in the workspace. See [What Claude remembers](/docs/claude-tag/users/memory).

## Lifecycle of a request

Every session, in any channel, follows the same five-step loop.

1. **The session starts.** Someone tags `@Claude` with a task that needs a working session, or a [scheduled routine](/docs/claude-tag/users/proactivity) runs. At a channel's top level, the channel's own session picks the message up and starts the thread's session.
2. **A sandbox builds.** Each thread gets its own isolated working environment.
3. **The working loop runs.** Claude works through the task with the channel's access, editing its checklist in place.
4. **The result lands in the thread.** An answer, a doc, a chart, or a pull request.
5. **A quiet period follows.** The sandbox is released while the thread persists; a new reply rebuilds it and starts the loop again.

![Flow diagram of one session in five numbered steps. Step 1, tag Claude in with an @Claude message carrying a task. Steps 2 and 3 happen inside the sandbox. Step 2, a sandbox builds, one per thread; step 3, the working loop runs through the task's steps using the channel's access. Step 4, Claude posts the result in the thread as an answer, a doc, a chart, or a pull request. Step 5, a dashed quiet period follows, where the sandbox is released while the thread persists. A dashed return arrow from the quiet period back up into the sandbox shows that a new reply rebuilds it and the loop continues.](https://mintcdn.com/claude-ai/5JFKyLlO7sHMMf5J/images/claude-tag/diagrams/session-loop.svg?fit=max\&auto=format\&n=5JFKyLlO7sHMMf5J\&q=85\&s=436dd451c4ab3ab0f0b072f85051e844)

Steps 1 and 2 are [starting a session](#start-a-session): a message tags Claude in, and a sandbox builds for that thread. Step 3, the working loop, is [the checklist](#how-the-checklist-updates) below. Steps 4 and 5, the result and the quiet period that follows, are covered in [What survives between replies](#what-survives-between-replies).

Every session runs in an ephemeral sandbox, a real working environment where Claude can read documents, run code, build charts, and open pull requests. Claude clones your GitHub repositories into the sandbox, edits them there, and pushes changes back to GitHub as a branch or pull request. The sandbox runs the same engine that powers Claude Code on the web, Anthropic's agent for writing and running code, which is why the results are working artifacts rather than chat.

Two threads in the same channel are two separate sessions with separate sandboxes; sessions don't share state directly.

A channel where Claude works at the top level, outside threads, also carries one session for the channel itself, separate from every thread's. That session reads the channel's top-level messages and handles top-level @-mentions, so context carries across separate top-level asks in the same channel; [What survives between replies](#what-survives-between-replies) covers how long it lives. For a task that needs investigation, tools, or a longer exchange, it starts a dedicated session in a thread under the message. At the channel's top level, [`!restart`](/docs/claude-tag/users/commands#restart-a-stuck-or-wrong-context-session) replaces the channel's session.

Even with nothing connected, every session starts from the same baseline.

* It reads its own thread and the channel's history, including pinned items
* It searches the workspace's content
* It writes and runs code inside the sandbox, which is how a chart comes out of a posted CSV, or a doc out of a long thread, with nothing wired up

### What Claude posts back

Claude posts each session's result in the thread you asked in, choosing the form that fits the work.

| Form | What it is | When you see it |
| :- | :- | :- |
| A reply | An answer, list, or summary as a Slack message | Questions and short results |
| A file or chart | Attached to the thread the way anyone shares a file | Data, images, generated documents |
| A page kept current | Any of the above, edited in place over time | Digests, indexes, standing reports |
| A hosted page | A web page published on claude.ai, linked in the thread | Dashboards, prototypes, reports |

A hosted page stays available after the session ends, and Claude updates it when you ask in the thread. Anyone with access to the channel can open it. [Artifact visibility](/docs/claude-tag/concepts/security-and-data#artifact-visibility) covers the access model.

For code work, the result is usually a draft pull request opened under the Claude GitHub App, with the link posted in the thread.

### How the checklist updates

For a longer task, Claude's first reply is a checklist, a live task list that it edits in place as it goes. Slack does not send notifications when a message is edited, so the thread can look frozen while the list is still moving.

A quiet thread usually means Claude is mid-task, not stuck. Open the thread. Checklist items checked off since you last looked mean the work is moving. In the walkthrough, nothing new arrived in anyone's notifications between 9:02 and 9:06, while the checklist ticked through fourteen threads of reading. If the work hits a wall, Claude usually says so in a reply rather than going silent. When a thread stays silent well past what the task should need, treat it as a stuck session; see [Claude reacted or started thinking, then never replied](/docs/claude-tag/users/troubleshooting#claude-reacted-or-started-thinking-then-never-replied).

### Channel access

Claude Tag connectors extend a session's reach into your own systems. An organization admin applies access to all of Slack, to one workspace, or to a single channel, either directly or through a [bundle](/docs/claude-tag/concepts/glossary#bundle), so the same request can do more in one channel than in another, and everyone in a given channel works with the same capability.

A thread locks in its skills, plugins, and custom instructions when it starts, and a running thread keeps that set. Connectors and domain rules are enforced on each request, so one an admin adds mid-thread works in a running thread. Claude doesn't announce a new connector in an existing thread; ask it to use the service by name. A new thread picks up every kind of change, so after a configuration change, start a new top-level thread.

#### How to identify access

Because access is set per channel rather than per person, the way to find out what a session can reach is to ask it, not to guess from your own permissions.

* **Ask what Claude can reach.** In any channel, `@Claude what can you access from this channel?` lists its current reach.
* **If Claude cannot reach something, the channel was not granted access.** Another channel may have the access, and an Owner or a [Claude Tag admin](/docs/claude-tag/admins/restrict-access#delegate-claude-tag-administration) of your Claude organization can add it. [How agent identity works](/docs/claude-tag/concepts/agent-identity) covers the model.
* **Personal connectors are separate from Claude Tag connectors.** A connector an admin applies to a channel is separate from a connector on your personal claude.ai account. Your own connectors work in your one-to-one DMs. Claude can also [use them in a channel](/docs/claude-tag/concepts/personal-connectors) for your own tasks, after you allow it.

### What Claude can do in other channels

A session works in the channel or DM where you asked, and it can also reach other public channels that Claude is a member of. For example, ask in `#team-eng` to "post a summary of this thread in #announcements", and Claude posts the summary in `#announcements` as a new top-level message.

Where you ask decides what Claude can do in the other channel:

| Where you ask | Read the other channel | Post, reply, or react there |
| :- | :- | :- |
| A public channel | Yes, unless the channel you ask in includes guests | Yes |
| A private channel | Yes, unless the channel you ask in includes guests | No |
| A group DM | Yes, unless the group DM includes guests | No |
| A one-to-one DM with Claude | Yes | New top-level posts only, each after you select **Approve and post** |

* **Attribution line**: every message Claude posts outside the conversation you asked from carries a line under it that names where it came from. When you ask in a thread, the line links back to that thread and names whoever last addressed Claude there, as in "Sent by Claude in #team-eng on behalf of @jordan". When you ask in a DM, the line names the person who approved the post, as in "Sent by Claude, approved by @jordan".
* **Replies**: when you ask from a channel, Claude follows the thread it posted into, so replies there reach the session you asked in. Claude reads them and responds in the conversation where you asked, not in the other thread. Replies don't reach it while the conversation where you asked includes guests or is shared with another organization. When you ask from a one-to-one DM, replies under the post don't reach your DM; reply in the DM to follow up.
* **Following a channel or thread**: ask Claude to watch another public channel or a thread in one, for example `@Claude follow #incidents and tell me here if anything mentions billing`. Claude must be a member of that channel. Claude reads new messages there and acts in the conversation where you asked, without posting in the followed channel. It doesn't receive them while the conversation where you asked includes guests or is shared with another organization. Ask Claude to stop following when it no longer matters. A follow you set up from a thread ends once that thread goes 7 days without a new message.
* **Which channels Claude can post into**: a public channel in the same Slack workspace that Claude is already a member of. Claude can't post into a Slack Connect channel or a [channel shared across workspaces](/docs/claude-tag/admins/restrict-access#channels-shared-across-workspaces-in-your-enterprise-grid), wherever you ask from.
* **If Claude isn't a member of the target channel**: when you ask from a channel, add Claude by sending `/invite @Claude` from inside the target channel. When you ask from a DM, approving the post adds Claude to the target channel.
* **Channels with guests**: Claude can post into a [channel that includes guests](/docs/claude-tag/admins/restrict-access#restrict-guest-channels) only when the **How should Claude work in channels with guests** setting covering that channel is **Full access**.

### One-off and scheduled tasks

A session starts the same way whether a person triggers it or a schedule does. A tagged task runs in its thread's session, and the sandbox is released once the work finishes. A routine runs the same loop on a schedule, a channel watch, or a repository event, with the channel's connections, so a recurring digest or watcher gets the same access a typed request would. See [set up routines](/docs/claude-tag/users/proactivity).

## Session context and memory

Every session runs the same lifecycle; what varies by place and thread is [what it can see](#conversation-context), [what survives idle](#what-survives-between-replies), and [what it remembers](#channel-and-workspace-memory).

### Conversation context

A session reads its own thread and its channel. Mentioning `@Claude` partway into an existing thread gives it a window of the thread's messages, not the whole thread, with other bots' replies filtered out. In long threads, restate anything critical.

Claude works in channels it has been added to, but workspace search can still find messages by keyword from public channels it's not a member of (the same search any Slack user has). Workspace search is unavailable in [channels that include guests](/docs/claude-tag/admins/restrict-access#restrict-guest-channels), and an admin can [limit search to channels Claude is in](/docs/claude-tag/admins/restrict-access#limit-which-channels-claude-can-search). Finding something is broader than being able to act somewhere; to have it participate in a channel directly, invite it with `/invite @Claude`.

### What survives between replies

A thread is durable, but the sandbox behind it is not. Durable means the thread stays in Slack, and everything Claude read and said in it is kept in the session's transcript on Anthropic's side, so the session can pick up where it left off whenever someone replies, for [as long as the session is kept](/docs/claude-tag/concepts/data-lifecycle#how-long-data-is-kept). Deleting messages or the thread in Slack doesn't remove them from that transcript. The sandbox is the computer where Claude runs commands and keeps working files for a task. A few minutes after a session finishes its turn, its sandbox is released, and the same session resumes in a fresh one when the next message arrives. A thread's session keeps resuming this way for as long as people use the thread. Claude replaces it with a new session in these cases.

| When | What Claude does |
| :- | :- |
| Someone sends [`@Claude !restart`](/docs/claude-tag/users/commands#restart-a-stuck-or-wrong-context-session) | Archives the session right away and starts a fresh one that rereads the thread |
| The session [gets stuck and fails](/docs/claude-tag/users/troubleshooting#claude-reacted-or-started-thinking-then-never-replied) | Starts the replacement when the next message arrives in the thread |
| The session is [deleted](/docs/claude-tag/concepts/data-lifecycle#delete-data-or-request-deletion), for example by a retention policy or through the Compliance API | Starts a new session when someone mentions Claude in the thread |

![Timeline with two lanes. The Slack thread lane is one continuous bar that persists from the moment a task starts. The sandbox lane below it is segmented, built when the task starts, released while the thread goes quiet, and rebuilt fresh when someone replies.](https://mintcdn.com/claude-ai/5JFKyLlO7sHMMf5J/images/claude-tag/diagrams/session-lifecycle.svg?fit=max\&auto=format\&n=5JFKyLlO7sHMMf5J\&q=85\&s=9a56231787b03f179e8d552d887778fc)

| | Survives idle periods |
| :- | :- |
| The conversation and its context | Yes, for [as long as the session is kept](/docs/claude-tag/concepts/data-lifecycle#how-long-data-is-kept) |
| Channel memory | Yes |
| Work pushed, posted, or opened as a PR | Yes, in the external system |
| Files that exist only in the sandbox | No. Claude recreates them if asked. |

For long tasks, ask it to push branches and post drafts as it goes, so deliverables are saved somewhere durable while the work is still running. See [Good habits](/docs/claude-tag/users/good-habits#give-every-task-a-definition-of-done).

A running thread isn't told about configuration changes an admin makes after it started, such as a new connection, plugin, skill, repository grant, or custom instruction. A new thread starts from the scope's current configuration, so after changing a scope, start a fresh thread to see the change.

The channel's own session, the one that handles top-level messages outside any thread, lives longer than a thread's. Claude replaces it with a fresh one after about an hour with no activity in the channel or its threads, or when the channel's configuration has changed since the session started. Claude also replaces a session once it's about a day old, but waits until the channel and the threads it's working in have gone quiet. These times are approximate and can change. Channel memory and the channel's history are unaffected, so the only visible effect is that Claude no longer carries what the previous session had been working on.

If Claude hasn't posted in a channel for a while, it may [stop reading new messages there](/docs/claude-tag/users/when-claude-responds#when-claude-stops-reading-a-channel), except in threads it's already part of. To get its attention again, mention `@Claude`. This only applies to channels set to **Respond automatically** that aren't [attached to on-call](/docs/claude-tag/admins/setup-oncall).

### Channel and workspace memory

Memory follows places the same way access does, and it accumulates for the team rather than for any individual.

Each channel, public or private, has its own notes, which Claude reads while working in that channel. From a public channel Claude can also save workspace notes, such as organization-wide conventions, and it reads those in every channel in the workspace.

A private channel reads the workspace notes but can't add to them. Everything Claude saves there goes to that channel's own notes.

To see what it holds, ask `@Claude what do you remember about this channel?`. Anyone in the channel can correct or remove entries. [What Claude Tag remembers](/docs/claude-tag/users/memory) covers reading, correcting, and adding to memory.

The whole model so far fits in one picture, with access set at the scope, memory kept per channel, work in progress per thread, and one-to-one DMs outside all of it.

![Diagram showing three nested levels. A scope container holds two channels, #platform-eng and #gtm-west, and each channel holds its own threads, like 'fix checkout latency' or 'pull deal state'. The private channel is marked with a lock. Callouts mark what lives at each level (identity and access at the scope, memory at the channel plus workspace notes shared from public channels, and work in progress at the thread). A DM with Claude sits below, outside every scope, and runs on your own account.](https://mintcdn.com/claude-ai/ZNX07pWnPReWiLwB/images/claude-tag/diagrams/three-levels.svg?fit=max\&auto=format\&n=ZNX07pWnPReWiLwB\&q=85\&s=78dfe70e5cf12007485d19baf47b803b)

One-to-one DMs are outside this picture; they run on your own account, as covered in [Team channels and personal DMs](#team-channels-and-personal-dms). An Owner can turn off DMs for the whole organization; see [Allow or disable direct messages](/docs/claude-tag/admins/restrict-access#allow-or-disable-direct-messages).

## What admins can see of your conversations with Claude

No page in Slack or in your organization's Claude Tag admin settings shows admins the individual messages people send Claude.

* **Analytics:** the [analytics page](https://claude.ai/analytics/claude-tag) reports spend by channel and by kind of work
* **Activity page:** the [**Activity** page](/docs/claude-tag/admins/audit) in Claude Tag admin settings, available to Owners, lists scheduled work, memory files, and network events
* **Slack threads:** everyone in a channel can read the threads where Claude works, admins included
* **Session transcripts:** Anthropic keeps a [transcript of each session](/docs/claude-tag/concepts/data-lifecycle#what-anthropic-stores). On the Enterprise plan with the [Compliance API](https://platform.claude.com/docs/en/api/compliance) enabled, your organization can read session transcripts through that API. See [Delete data or request deletion](/docs/claude-tag/concepts/data-lifecycle#delete-data-or-request-deletion) for what the Compliance API can and can't do with Claude Tag sessions.

## Related resources

* [Getting started](/docs/claude-tag/users/getting-started): hand Claude your first task
* [How agent identity works](/docs/claude-tag/concepts/agent-identity): why an admin sets access per channel, and how credentials reach your tools
* [Good habits](/docs/claude-tag/users/good-habits): write tasks that survive the sandbox lifecycle