# Personal connectors in channels
Source: https://claude.com/docs/claude-tag/concepts/personal-connectors

Claude can use your own claude.ai connectors, called personal connectors, for your tasks in a Slack channel. See how you approve connector use, when Claude asks you to review a result before posting it, and what other people in the channel can reach.

Personal connectors are the tools you add to your own claude.ai account, like your calendar or your email. When a task you ask for in a Slack channel needs one of your own tools, Claude can offer to use your connector for it.

Personal connectors in channels are on for every organization on the Team plan, with nothing for an admin to set up. On Team and Enterprise plans, an admin manages what Claude holds for review on the **Personal connectors** tab under **Claude's access** at [`claude.ai/admin-settings/claude-tag`](https://claude.ai/admin-settings/claude-tag?access=personal); see [Admin controls for personal connectors](#admin-controls-for-personal-connectors). A channel also keeps working with the Claude Tag connectors an admin attached to it, as described in [how agent identity works](/docs/claude-tag/concepts/agent-identity).

## Where your connectors apply

Claude can use your personal connectors for the requests you make in a channel.

* **Approval**: Claude asks you before it starts using your connectors in a channel.
* **Access**: Claude works with your permissions and reaches only what your account can reach.
* **Attribution**: Claude records what it does under your name.
* **Review**: Before results post to the channel, you can [review every result, or only the ones a sensitive-content check flags](#review-results-before-posting).

Claude uses your connectors only while working on a request you made yourself.

* **You ask in a channel.** When your task needs one of your own tools, Claude can use your connector for it. The channel also uses the Claude Tag connectors an admin attached to it, and everyone who asks there gets the same access.
* **Someone else asks in a channel.** Your connectors serve only you. Their request doesn't control or use your connectors, even in a shared channel.
* **Claude starts work on its own.** [Routines](/docs/claude-tag/users/proactivity) and other work Claude starts on its own in a channel use the channel's own access, never your connectors.
* **You ask in a [group DM](/docs/claude-tag/users/group-dms).** Claude uses your connectors after you allow it, and only your own requests use them.
* **You ask in a one-to-one direct message (DM).** Your connectors apply on their own, because a DM runs on [your own claude.ai account](/docs/claude-tag/concepts/agent-identity#direct-message-channels).

To add a connector to your account, follow [Get started with connectors](/docs/connectors/getting-started). To disconnect or remove one, see [Manage or disconnect a connector](/docs/connectors/getting-started#manage-or-disconnect-a-connector). To find a connector for a service you use, see [Connectors directory](/docs/connectors/directory).

### Example calendar request in a channel

This example shows what you see when a request you post in a channel needs your calendar. Google Calendar is connected on your claude.ai account.

1. You post `@Claude find a free 30-minute slot on my calendar Thursday afternoon` in a channel.
2. Claude replies in the thread with a prompt only you can see, asking whether it may use your connectors for this request.
3. You choose [**Allow with review**](#approve-connector-use).
4. Claude reads your calendar with your account's access and shows you the slot it found.
5. You approve the slot, and Claude posts it to the thread.

If a teammate posts the same request, Claude can offer to use the calendar connected on their own claude.ai account. Claude never uses your connector for their request.

### What Claude Tag connectors in a channel can reach

Claude Tag connectors an admin attached to the channel give everyone in the channel the same access. They use the account the admin set up for Claude in each service, so Claude reaches whatever that account can reach, whoever asks.

If a Claude Tag connector in the channel can open a document your own account can't, Claude can still read and summarize it in that channel when you ask. See [agent access](/docs/claude-tag/concepts/agent-identity#agent-access) for how admins limit what a channel can reach.

## Control connector use

### Approve connector use

By design, Claude asks before it starts using your connectors in a channel. The first time a task calls for one of your connectors, Claude shows you a prompt in the thread that only you can see, with three choices:

* **Allow** starts the work in auto mode. Claude uses your connectors as the task needs them and checks with you before posting anything that looks sensitive.
* **Allow with review** starts the work and shows you every result to approve before it posts to the channel.
* **Don't allow** declines this request, and Claude doesn't use your connectors. A later request can prompt you again.

To save **Allow** or **Allow with review** for future tasks in every channel, select the **Use this choice for future requests** checkbox on the prompt before you choose. Once you've saved a choice, Claude starts a task you @-mention it for without showing the prompt.

To change a saved answer, open the Claude app in Slack and select its **Home** tab. The **Home** tab offers **Auto mode**, **Ask every time**, and **Allow with review**. **Ask every time** is the setting before you save a choice.

### Tool permissions for personal connectors

Once you've allowed a task, with **Allow** or **Allow with review**, Claude doesn't ask you about every tool it uses.

This table shows what Claude does with a connector's tool in a channel thread, for each permission the tool can have:

| Permission | Who sets it | What Claude does in a channel thread |
| :- | :- | :- |
| **Always allow** | You, under [**Tool permissions**](/docs/connectors/getting-started#manage-or-disconnect-a-connector) | Uses the tool without asking you. |
| **Needs approval** | You | Uses the tool without asking you when it helps with what you asked for. Auto mode stops actions that look risky or uninvited, such as creating a ticket you didn't ask for. [Auto mode in Cowork](https://support.claude.com/en/articles/13345190-get-started-with-claude-cowork) treats this setting the same way. |
| **Always ask** | You | Doesn't use the tool. |
| **Always ask** (previously **Needs approval**) | An Owner, for the whole organization | Asks you before each use, in a prompt only you can see. |
| **Blocked** | You, or an Owner for the whole organization | Doesn't use the tool. |

### Review results before posting

Claude can hold a result and show it to you before anything posts to the channel. When you chose **Allow with review**, Claude holds every result. When you chose **Allow**, Claude holds a result when the content looks sensitive and posts the rest directly.

Before a result posts directly, Claude checks it for private or sensitive content and holds anything the check flags so you can review it first. The check looks for content such as:

* Credentials and secret keys
* Personal identifiers
* Compensation, HR, and performance records
* Personnel changes, including layoffs, offboarding, hiring, and candidates
* Customer, deal, and other commercial information
* Privileged legal material
* Company strategy, unannounced plans, and in-flight projects
* Protected-class information
* Medical and health information
* Security incidents

The check is a screen, not a guarantee, and it doesn't consider whether other people in the channel have the same access you do. For sensitive topics, choose **Allow with review** so you see every result before it posts, and use judgment about what you bring into a shared channel.

Once you approve a held result, Claude posts it in the thread where you asked.

### Admin controls for personal connectors

To manage personal connectors for the whole organization, an admin goes to [`claude.ai/admin-settings/claude-tag`](https://claude.ai/admin-settings/claude-tag) and selects the **Personal connectors** tab under **Claude's access**. The settings on the tab apply to every workspace and channel.

* **Require human review of every message that uses personal connectors.** On the Enterprise plan, an admin can turn this switch on so that Claude holds every result for the requester's review, not only the ones the [sensitive-content check](#review-results-before-posting) flags. With it on, the prompt no longer offers **Allow** and the **Home** tab no longer offers **Auto mode**. With it off, and on the Team plan, which has no such switch, each member's own [choice](#approve-connector-use) decides which results Claude holds.
* **Sensitive information requiring review.** Shows examples of what the check looks for. An Owner can add topics of their own under **Additional topics**, for example "Board meeting notes are confidential", and Claude holds results that touch them.

Reviewing a result doesn't undo what Claude already did, such as creating a ticket. To have Claude ask before each use of a tool, an Owner sets that tool to **Always ask** in [**Organization settings > Connectors**](https://claude.ai/admin-settings/connectors). The setting applies wherever members use the connector in Claude, as well as in Slack. For the steps, see [Restrict actions within connected services](https://support.claude.com/en/articles/11176164-use-connectors-to-extend-claude-s-capabilities).

There is no setting that turns personal connectors in channels off for an organization. To keep a service out of channels entirely, manage the connector itself in your organization's [connector settings](/docs/connectors/getting-started).

On the Enterprise plan, keep Claude Opus 5 turned on under **Model access** on your organization's [**Models**](https://claude.ai/admin-settings/models) page, which an Owner or Admin can edit. With Claude Opus 5 turned off for the organization, Claude declines tasks that need a member's personal connectors, whichever model the thread runs on. Claude runs the checks on those tasks on Claude Opus 5, and other channel work continues. For the member's side of this, see [Claude says it needs Claude Opus 5 to use my personal connectors](/docs/claude-tag/users/troubleshooting#claude-says-it-needs-claude-opus-5-to-use-my-personal-connectors).

### Stop connector use

To stop a task that's using your connectors, select **Stop** under the message in the task's thread where Claude says it's going to use your connectors. Only you can see the **Stop** button.

## How Claude protects your connectors

Other people can't use your connectors. Requests other people make to Claude in your task's thread run with the access an admin applied to the channel, not with your connectors.

While Claude works on your connector task, it is designed to take direction from you. Other people's messages in the thread reach Claude as information about the task, not as instructions. A message that tells Claude to change course or share what it found can't use your connectors, and Claude is designed not to let it redirect your task.

Claude treats anything else it reads while it works the same way. A web page it visits, a comment on a GitHub pull request, or a Slack conversation you ask it to summarize can all contain text written to look like instructions for Claude, a technique called prompt injection. Claude is designed to treat what it reads as material to weigh rather than commands to follow.

## What other people in the channel see

Results stay visible in the channel. What Claude posts back to a channel thread is readable by everyone there, like any other work Claude does in a channel. Claude's detailed work on a task you approved lives in a session only you can open. The work runs with your permissions and is recorded under your name.

## Related resources

* [How agent identity works](/docs/claude-tag/concepts/agent-identity): whose identity and access Claude uses in channels and DMs
* [Connectors](/docs/connectors/getting-started): set up and manage connectors on your claude.ai account
* [Get started](/docs/claude-tag/users/getting-started): hand Claude your first task in a channel