# Security and data handling
Source: https://claude.com/docs/claude-tag/concepts/security-and-data

How Claude Tag attaches credentials outside the sandbox, limits where a channel session's requests can go, and controls who can see artifacts and invoke Claude.

In channels, Claude acts under its own service accounts. By default it can read and post in Slack channels it's been added to and search public channels by keyword; it has no access to your external systems until an Owner or a [Claude Tag admin](/docs/claude-tag/admins/restrict-access#delegate-claude-tag-administration) adds Claude Tag connectors. An admin chooses where each connector applies, from every channel down to one, and the actions Claude takes in connected tools are attributable to its own service accounts.

Every channel request, whether a person typed it or a schedule triggered it, follows the same path: it runs in an isolated sandbox, and the credentials you provision aren't placed in that sandbox. In an Anthropic-hosted environment, requests leave that sandbox through Agent Proxy, or through a separate GitHub proxy for [GitHub API requests and git operations](#network-egress), and reach your systems under the agent's own accounts. For pages Claude opens with its built-in fetch tool, see [Web search vs. network requests](/docs/claude-tag/concepts/agent-identity#web-search-vs-network-requests). Sessions in a [self-hosted environment](https://code.claude.com/docs/en/self-hosted-environments) run on runners inside your network. In those sessions, Claude can use the connectors an admin adds, but only through a [self-hosted Agent Proxy](#what-a-self-hosted-agent-proxy-sends-to-anthropic). [Federated connections](/docs/claude-tag/admins/federated-access/limits#where-federated-connections-work) need an Anthropic-hosted environment.

One-to-one DMs from members who have connected a Claude account run on the member's own claude.ai account instead and are covered separately on [How agent identity works](/docs/claude-tag/concepts/agent-identity#direct-message-channels). For DMs from members who haven't, see [Direct messages from members without a Claude account](/docs/claude-tag/admins/restrict-access#access-in-a-direct-message-from-a-member-without-a-claude-account).

## How a request travels

Each Slack thread runs in its own sandbox. In an Anthropic-hosted environment, each outbound call from that sandbox, other than a [GitHub API request or a git operation](#network-egress), passes through the same checkpoints.

![Diagram showing the request path across three zones, labeled your Slack workspace, Anthropic's infrastructure, and your systems. A task mentioned in the Slack workspace runs in a session sandbox in the middle zone, one sandbox per thread, holding no stored credentials. Outbound requests pass to Agent Proxy, which injects the credential drawn from the credential store; a request that no rule, domain entry, or environment network access setting allows is blocked. Credentialed requests reach your systems, like an issue tracker, a data warehouse, monitoring, or any HTTP API. A dashed return path shows results posting back in the thread, as Claude.](https://mintcdn.com/claude-ai/y3Hxae32FdEU67_n/images/claude-tag/diagrams/request-path.svg?fit=max\&auto=format\&n=y3Hxae32FdEU67_n\&q=85\&s=0cf396f807a5bc0ed4aec73a9feb5d06)

| Checkpoint | The guarantee |
| :- | :- |
| The sandbox | Credentials you provision aren't placed in it |
| Agent Proxy | Injects credentials from the credential store at request time, and blocks a request that no [credential's allowed websites](/docs/claude-tag/admins/add-connections#set-allowed-websites), [allowed domain](/docs/claude-tag/admins/add-connections#allow-a-host-without-a-credential), or [environment network access level](/docs/claude-tag/admins/add-connections#broad-web-access-through-the-environment) allows; GitHub API requests and git operations go through the separate [GitHub proxy](#network-egress) instead |
| Your systems | See the agent's own accounts, so its actions there are attributable |

### Compute and the sandbox

Sessions run in ephemeral sandboxes, the same infrastructure that runs [Claude Code on the web](https://code.claude.com/docs/en/web-quickstart). Each Slack thread gets its own sandbox.

When a thread goes quiet, its sandbox is released; replying in the thread builds a fresh one. What persists across that release and rebuild:

* **Persists:** The thread, its visible work, and anything pushed to a branch, opened as a pull request, or posted into Slack.
* **Does not persist:** Files that existed only inside the sandbox. To keep generated files, ask Claude to push them to a branch or post them in the thread.

> [!WARNING]
>
> In a [self-hosted environment](https://code.claude.com/docs/en/self-hosted-environments), give each session its own container. Sessions that share a container or a disk can read and change each other's local copies of transcripts and memory, including memory from private channels and [group DMs](/docs/claude-tag/users/group-dms). See [Create the environment and choose it on a scope](/docs/claude-tag/admins/customize#create-the-environment-and-choose-it-on-a-scope) for the runner settings.

Claude Tag retains channel memory and session transcripts. Because of that retention, Claude Tag isn't available to organizations with Zero Data Retention (ZDR) enabled. Claude Tag also isn't available to organizations with a customer-managed encryption (CMEK) policy, or to organizations that have the [HIPAA configuration applied to Claude Code (local mode) and Cowork (local mode)](/docs/claude-tag/admins/healthcare#plan-and-organization-requirements).

### Credential storage

Credentials you provision are kept in a separate credential store, not in the proxy itself. When an outbound request matches a rule, [Agent Proxy](/docs/claude-tag/concepts/agent-identity#agent-proxy), the network layer between the sandbox and any external host, retrieves the credential from that store and injects it at the boundary, outside the sandbox.

This means:

* **A saved credential is not displayed again.** The setup screens are write-only.
* **In an Anthropic-hosted environment, the credential travels only to the hosts you named** when you added it. For sessions behind a self-hosted Agent Proxy, see [Credentials with a self-hosted Agent Proxy](#credentials-with-a-self-hosted-agent-proxy).
* **You can narrow the credential further**, to one host, one path prefix, or read-only methods; see [Restrict by path or method](/docs/claude-tag/admins/add-connections#restrict-by-path-or-method).

### Network egress

In an Anthropic-hosted environment, outbound traffic from a channel session's sandbox is default-deny, apart from its GitHub API requests and git operations. Requests go only to hosts an allow layer covers, and the layers are a [credential's allowed websites](/docs/claude-tag/admins/connections/custom#fill-out-the-custom-tool-form), the [allowed domains](/docs/claude-tag/admins/add-connections#allow-a-host-without-a-credential) that apply to the channel, and the network access setting of the [environment](/docs/claude-tag/concepts/glossary#environment) the scope's sessions run on. A new environment's default level, **Limited access**, already covers a [documented set of package registries and developer hosts](https://code.claude.com/docs/en/cloud-environments#default-allowed-domains). See [Agent Proxy](/docs/claude-tag/concepts/agent-identity#agent-proxy) for what happens to a request under each layer.

![Flow diagram across two zones, labeled Anthropic's infrastructure and your systems. In the first zone, a session sandbox that holds no stored credentials sends every outbound request to Agent Proxy, which matches it against admin rules. Three outcomes branch toward your systems: on a rule match, the credential is attached at the boundary and the request proceeds; on an allowlist-only match, from an allowed domain or the environment's network access setting, the request is sent without credentials; on no match, the request is blocked entirely (the default-deny outcome) and the host is unreachable.](https://mintcdn.com/claude-ai/f29MqpCRlPctgTn5/images/claude-tag/diagrams/proxy-decision.svg?fit=max\&auto=format\&n=f29MqpCRlPctgTn5\&q=85\&s=f87bc9ca2d2de09e4feda0a60695e9bd)

Because requests to any other host are blocked, data leaves an Anthropic-hosted sandbox only to hosts an allow layer covers and to GitHub through the GitHub proxy. An admin sets the allowed websites on each credential and the allowed domains. An admin sets the environment's network access level, which defaults to **Limited access**, from the **Cloud environments** page in [admin settings](https://claude.ai/admin-settings). See [Set allowed websites](/docs/claude-tag/admins/add-connections#set-allowed-websites) and [Allow a host without a credential](/docs/claude-tag/admins/add-connections#allow-a-host-without-a-credential).

> [!NOTE]
>
> For which settings apply to pages Claude opens with its built-in fetch tool, see [Web search vs. network requests](/docs/claude-tag/concepts/agent-identity#web-search-vs-network-requests).

Allow-all egress is a `*` domain. The entry admits requests to any host on the ports it lists, still without credentials. Private and internal network addresses and cloud metadata endpoints remain blocked in an Anthropic-hosted environment. A [self-hosted Agent Proxy](https://code.claude.com/docs/en/self-hosted-agent-proxy-reference#cloud-services-and-refused-address-ranges) refuses session requests to link-local and known cloud metadata addresses, and connects to private address ranges. See [Allow all hosts](/docs/claude-tag/admins/add-connections#allow-all-hosts).

In an Anthropic-hosted environment, a channel session's GitHub API requests and git operations go through a dedicated GitHub proxy, which keeps the GitHub credential outside the sandbox. A credential's allowed websites, an allowed domain, and the environment's network access setting don't govern them. Instead, GitHub API requests, source archive downloads, and anything in a private repository are limited to the repositories an admin granted to the channel. The GitHub proxy refuses them for a repository the session doesn't have. Git may still be able to clone public repositories that an admin didn't grant, with no credential. See [How granted repositories reach a session](/docs/claude-tag/admins/configure-github#how-granted-repositories-reach-a-session) for how a granted repository becomes one Claude can use, and [GitHub proxy](https://code.claude.com/docs/en/cloud-environments#github-proxy) in the Claude Code docs for the push and GraphQL restrictions it also applies.

### Service accounts

In channels, Claude acts under service credentials of its own, not under the account of the person who tagged it. The Slack surface is the Claude app, code work goes through the Claude GitHub App, and every other connected tool uses a service account whose credential a [connector](/docs/claude-tag/concepts/glossary#connection) holds. See [How agent identity works](/docs/claude-tag/concepts/agent-identity) for the full model.

A connector's credential belongs to that agent identity and is shared by everyone in the channels where it applies. Anyone in one of those channels can ask Claude to act with the credential, so whatever the connected account can read or write is available to every member of those channels. Connect a dedicated identity you control for each service, such as a `claude@yourcompany.example.com` seat or a native service account, rather than a personal login. A dedicated account keeps the agent's actions separately auditable in each tool's logs and lets you revoke its access without affecting a person; see [Create a dedicated account per service](/docs/claude-tag/admins/add-connections#create-a-dedicated-account-per-service).

One-to-one DMs with `@Claude` from a member who has connected a Claude account run on that member's own claude.ai account instead, with that member's personal connectors, and work there is attributed to them, except pull requests, which the Claude GitHub App authors from DMs as well. For DMs from members who haven't, see [Direct messages from members without a Claude account](/docs/claude-tag/admins/restrict-access#access-in-a-direct-message-from-a-member-without-a-claude-account). An Owner can turn off DMs for the whole organization; see [Allow or disable direct messages](/docs/claude-tag/admins/restrict-access#allow-or-disable-direct-messages).

Claude uses a user's [personal connectors in a channel](/docs/claude-tag/concepts/personal-connectors) only for that user's own tasks, after the user allows it. The work runs with that user's permissions and is recorded under their name. Requests other people make to Claude in the task's thread run with the channel's own access, not with that user's connectors. Claude is designed to take direction from the connector's owner, treating what other people post in the thread as information for the task rather than as instructions, and the owner can tell Claude in the task's thread to stop. On the Enterprise plan, an admin can require [the user's review of every result](/docs/claude-tag/concepts/personal-connectors#admin-controls-for-personal-connectors) before it posts. See [Personal connectors in channels](/docs/claude-tag/concepts/personal-connectors).

### Isolate credentials between channels

A channel session can use only the access an admin applied in one of these places:

* **The channel itself.** Access added on the channel's page, or a bundle applied to the channel, reaches that channel. If the channel is public, this access can also carry over to public code channels (Slack channels dedicated to one piece of work) started from it.
* **The channel's workspace.** Access added on the workspace's page, or a bundle applied to the workspace, reaches every channel of that workspace.
* **All of Slack.** Access added on the **Slack** page, or a bundle applied there, reaches every channel of every paired workspace. The first credential you add for a service on the **Claude's connectors** tab is on here as soon as you save it. See [how scopes inherit](/docs/claude-tag/admins/attach-to-scope#how-scopes-inherit).
* **A channel rule.** A bundle an Owner applies to a channel name pattern reaches every matching channel in all of Slack or in one workspace, including channels created or renamed later.

Access applied anywhere else in your organization is invisible to the session, and no request from the session's sandbox can carry a credential that doesn't apply to its channel.

For example, if a bundle holding finance credentials applies only to one private channel, sessions in every other channel run as if that credential doesn't exist. If the same bundle applies to a workspace or to all of Slack instead, every channel beneath it gets that access, so isolation comes from where the access applies, not from the bundle itself.

To confine a credential to one channel:

1. Apply it to that channel and nowhere broader. The first credential you add for a service on the **Claude's connectors** tab applies in all of Slack as soon as you save it. To keep the credential out of other channels from the start, add it in one of these ways instead:
   * In a bundle whose **Where it applies** list holds only that channel.
   * From the channel's page. Under **Claude's access**, click **Add** and select **Connector**. On the dialog's **Connectors** tab, select the service under **Connect new** and click **Continue**. The credential you enter in the connect form is added to that channel only.
   * On the page of a connector already on the **Claude's connectors** tab, select **Add credential** from the **⋮** menu at the top of the page. The new credential is off everywhere until you pick it in the channel's row under **Assign access**, selecting **Add place** if the channel isn't listed.
2. Keep the channel private. Access on a public channel [reaches anyone who joins](/docs/claude-tag/admins/attach-to-scope#attach-to-a-channel) and can carry over to public code channels started from it.
3. Open the channel from the **Channels** tab under **Claude's access** at [`claude.ai/admin-settings/claude-tag`](https://claude.ai/admin-settings/claude-tag) and check its **Claude's access** table. It lists the access that reaches the channel, and an item a bundle brings is listed under that bundle's row. The **Inheritance** column shows whether each bundle, and each item outside a bundle, was added on the channel's page or inherited from the workspace or from **Slack**.

In a channel shared with another company through [Slack Connect](/docs/claude-tag/admins/restrict-access#slack-connect-channels), once Claude is turned on there, it has the connector credentials from the [bundles attached directly to that channel](/docs/claude-tag/admins/restrict-access#what-access-claude-has-in-a-slack-connect-channel), including bundles attached before the channel was shared. It also has those from any bundle attached specifically for Slack Connect channels, and it can use them for anyone it answers there, including the other company's people. Credentials inherited from the workspace or the **Slack** page don't reach that channel, and neither do members' [personal connectors](/docs/claude-tag/concepts/personal-connectors). Before you share a channel that already has bundles, check its **Claude's access** table and [remove the channel from any bundle](/docs/claude-tag/admins/attach-to-scope#choose-where-a-bundle-applies) you don't want used for the other company's people.

When you ask Claude in one channel to post into another, Claude works with the access and instructions of the channel you asked in, not the target channel's. From a private channel, Claude doesn't post anywhere else, and nothing asked elsewhere makes Claude post into a private channel. [What Claude can do in other channels](/docs/claude-tag/concepts/how-it-works#what-claude-can-do-in-other-channels) covers where Claude can post from each place you ask.

Isolating a credential doesn't isolate what Claude knows. The [workspace notes](/docs/claude-tag/users/memory) it saves from a public channel are read by sessions in every channel of the workspace, and it can [search public channels by keyword](/docs/claude-tag/admins/restrict-access#controls-that-aren%E2%80%99t-available) without being added to them, the same way any workspace member can.

## What a self-hosted Agent Proxy sends to Anthropic

A [self-hosted Agent Proxy](https://code.claude.com/docs/en/self-hosted-agent-proxy) is a proxy you run in your own network to carry the outbound traffic of sessions in a [self-hosted environment](https://code.claude.com/docs/en/self-hosted-environments). It asks Anthropic how to handle the requests it checks, adds credentials for the request's host, and forwards the request from your network. It's separate from [Agent Proxy](/docs/claude-tag/concepts/agent-identity#agent-proxy), which Anthropic runs for Anthropic-hosted environments.

The self-hosted Agent Proxy is in public beta. Before you set one up, check the [limits of the self-hosted Agent Proxy](https://code.claude.com/docs/en/self-hosted-agent-proxy#limits-of-the-self-hosted-agent-proxy).

With or without the self-hosted Agent Proxy, what Claude reads and writes in a session reaches Anthropic, such as in the session's transcript. For Claude Tag sessions and the sessions and routines they start, Anthropic can also keep [network events](/docs/claude-tag/concepts/data-lifecycle#network-events-from-a-self-hosted-agent-proxy) for requests through the proxy, on a [best-effort basis](/docs/claude-tag/admins/audit#what-the-network-events-export-can-miss).

### Request details a self-hosted Agent Proxy sends to Anthropic

When a session sends a request over HTTP or HTTPS, the proxy sends Anthropic a check that describes the request before it forwards anything. Requests to the Anthropic API itself can [go through without their own check](https://code.claude.com/docs/en/self-hosted-agent-proxy-data#api-calls-through-the-agent-proxy).

* **Sent in the check**: details of the request, including its method, scheme, host, port, path, and content length. The check also carries a random request ID, the features the proxy supports, and a credential for the session. By default, it carries the whole query string and every header the proxy doesn't remove, with its value, including cookies and API keys in headers other than `Authorization`.
* **Removed before the check**: the session's `Authorization` header and `Proxy-Authorization`. When the proxy forwards the `Authorization` header, it sends it only to the request's own host. You can set the proxy to remove more headers, which also removes them from the requests it forwards. For `Authorization` and the headers you remove, Anthropic receives the names, not the values. A credential for the session still reaches Anthropic, in its own field.
* **Redacted in the check**: you can set the proxy to have the check carry `redacted-by-agent-proxy` in place of a header or query value. Redaction of query values is best effort. The host and your [request hook](#request-hooks-on-a-self-hosted-agent-proxy) still get the real value. These settings don't apply to request paths or to [GitHub traffic the proxy relays](#github-traffic-the-proxy-relays) to Anthropic. Redaction doesn't change the values in a request the proxy forwards. In a request to one of Anthropic's own hosts, the real values of what you redact still reach Anthropic or the provider that serves the site. To set up redaction, see [Redact or strip header and query values](https://code.claude.com/docs/en/self-hosted-agent-proxy-hooks#redact-or-strip-header-and-query-values).
* **Not in the check today**: request and response bodies. Today, bodies pass directly between the proxy and the host, except in [GitHub traffic the proxy relays](#github-traffic-the-proxy-relays) to Anthropic. When the host is Anthropic's, such as one the proxy [allows by default](https://code.claude.com/docs/en/self-hosted-agent-proxy-reference#anthropic-hosts-allowed-by-default), the request reaches Anthropic or the provider that serves the site, body included. For example, a third-party provider serves `code.claude.com/docs` and `claude.com/docs`.
* **Connections to the Anthropic API**: by default, runners behind the proxy and their sessions hold tokens that work only through a self-hosted Agent Proxy for their environment. Some tokens on the runner also work without the proxy, such as the secret it starts with. By default, the proxy decrypts these connections, which carry model calls, [claude.ai connector calls](https://code.claude.com/docs/en/self-hosted-environments-deploy#connector-traffic-leaves-your-network), and the session's transcript. In memory, it keeps the runner and session tokens that the Anthropic API accepts directly. The proxy also sees the secret a runner starts with, either the environment secret or an on-demand runner's single-use secret, and sends it to Anthropic to check it. For details, see [API calls through the self-hosted Agent Proxy](https://code.claude.com/docs/en/self-hosted-agent-proxy-data#api-calls-through-the-agent-proxy).
* **The proxy's own calls**: the proxy also calls the Anthropic API to get short-lived tokens with its Agent Proxy key, to get Anthropic API tokens for runners and sessions, to send a heartbeat about every 30 seconds with details such as a random ID and its version, and to fetch the certificate authority (CA) certificate for the GitHub relay. The running proxy sends no telemetry and calls no other Anthropic address for itself. Separately, on a VM and in Kubernetes, the proxy's own Claude Code downloads the proxy's binary from the Anthropic API. On a VM, that Claude Code is installed and updated from `claude.ai` and `downloads.claude.ai`. The proxy's `doctor` command also checks that it can reach `downloads.claude.ai`.

### Request hooks on a self-hosted Agent Proxy

To limit what Anthropic receives, install a request hook on the proxy's machine. The hook sees each request to a host other than `api.anthropic.com`, including its body up to a size limit you can set, before the proxy sends the check.

A request the hook blocks or answers itself isn't sent to Anthropic, but what the hook returns goes to the session and can appear in the session's transcript. What Claude writes in the session, such as the command that made the request, still reaches Anthropic. To write and install a hook, see [Request hooks](https://code.claude.com/docs/en/self-hosted-agent-proxy-hooks#request-hooks).

### GitHub traffic the proxy relays

When a session uses [Anthropic-managed git](https://code.claude.com/docs/en/self-hosted-environments-deploy#use-the-anthropic-git-proxy), so that Anthropic makes the session's GitHub requests, the proxy decrypts the session's requests to github.com, which serves git, and to GitHub's API, upload, and archive hosts. These can include requests to a GitHub Enterprise host your organization has registered with Claude, even in a session whose repositories are all on github.com. The proxy sends each of those requests to Anthropic whole, and Anthropic makes the request as the session's GitHub identity. Requests from tools other than git are relayed too, when they trust the proxy's [interception CA](https://code.claude.com/docs/en/self-hosted-agent-proxy-setup#trust-the-cas-of-a-self-hosted-agent-proxy).

Anthropic receives cookies, tokens in the query string, and the body of each relayed request, and GitHub's response. The proxy removes `Authorization`, `Proxy-Authorization`, and the headers you set it to remove, so a token a tool sends to GitHub in `Authorization` isn't used. The relayed request uses the session's Anthropic-managed git access. Values in a query string or a body aren't removed.

### Credentials with a self-hosted Agent Proxy

The proxy can add a credential from its secrets file, from its own cloud identity, or from credentials saved in your organization's settings. A secret from the secrets file, or a Google Cloud ID token the proxy creates, isn't sent to Anthropic unless the entry's `allowed_hosts` includes an Anthropic host or a response gives it to the session. A service can repeat it in a response, and a call that uses the proxy's cloud identity can return it. What the session reads can reach Anthropic, such as in its transcript.

* **The proxy's secrets file**: each entry names where the proxy reads the secret, such as a file or an environment variable, and the hosts the secret may be sent to. An entry can also read its secret from AWS Secrets Manager or Google Cloud Secret Manager. The proxy reads the secret itself. For the steps on the proxy's side, see [Use a secret reference](https://code.claude.com/docs/en/self-hosted-agent-proxy-credentials#use-a-secret-reference). To use an entry, refer to it by its id in a credential:
  * **Reference checkbox**: once one of your organization's self-hosted environments has an Agent Proxy key that isn't revoked or expired, the [custom connector form](/docs/claude-tag/admins/connections/custom) shows a **Use secret references from your self-hosted agent proxy** checkbox to someone with permission to manage your whole organization. It appears when they add a credential to a bundle or replace a bundle credential's secret.
  * **Enter the reference**: make sure the checkbox is selected, and enter the entry's id in place of the secret's value, such as in the **Secret reference** column for a header value. Anthropic stores the reference in place of that value.
  * **If you don't see the checkbox**: don't type a reference into the value field, which saves it as the secret itself. Check [when the form offers secret references](https://code.claude.com/docs/en/self-hosted-agent-proxy-credentials#when-the-form-offers-secret-references). If you don't have permission to manage your whole organization, ask someone who does to save the credential.
* **The proxy's own cloud identity**: on AWS or Google Cloud, the proxy can sign requests or get tokens as its own identity. The proxy doesn't send that identity's credentials to Anthropic unless a service repeats a token, or a call that uses the identity returns credentials, in a response to the session. To limit what sessions can do with that identity, see [Cloud identity for the self-hosted Agent Proxy](https://code.claude.com/docs/en/self-hosted-agent-proxy-credentials#cloud-identity-for-the-self-hosted-agent-proxy).
* **Credentials saved in your organization's settings**: Anthropic stores the credential. A static secret, such as a bearer token, a password, or an AWS secret access key, goes to the proxy when a request needs it. For a private key or a Google Cloud service account key, the proxy gets only a token made from it, whose lifetime the provider sets. The key stays with Anthropic. For a service your organization signed in to with OAuth as a bundle credential, the proxy gets that service's access token.

### Set the self-hosted Agent Proxy to refuse secrets from your organization's settings

You can set the proxy to [refuse secrets from your organization's settings](https://code.claude.com/docs/en/self-hosted-agent-proxy-credentials#refuse-secrets-from-your-organization%E2%80%99s-settings), which it accepts by default. Anthropic then refuses requests through that proxy that need saved secrets, header values set in a rule, tokens for an OAuth sign-in, or tokens made from a saved private key or service account key. Credentials that use a secret reference to the secrets file still work, and the proxy still gets the [Anthropic API tokens](#request-details-a-self-hosted-agent-proxy-sends-to-anthropic) it keeps for runners and sessions.

## Artifact visibility

A session can publish an artifact, a web page hosted on claude.ai with the link posted in the thread, and the page stays available after the sandbox is released. Anyone with access to the source Slack channel can open it, which in a public channel covers everyone in the workspace.

Channel members with a Claude account in your organization can share the page with other people in the organization, or with the whole organization unless an Owner turns off the **Organization-wide sharing** toggle in [**Organization settings > Artifacts**](https://claude.ai/admin-settings/artifacts). Turning that setting off doesn't stop a channel member from sharing the page with another channel that they and Claude are both in, public channels included.

Someone who opens the link without channel access or a share can't see the page. If they're signed in to your organization, they can select **Request access**, and a source channel member with a Claude account in your organization can approve or decline the request under the page's **Share** button.

To update the page, ask Claude in the Slack thread, or [send Claude a comment on the page](/docs/claude-tag/users/use-cases/create-artifacts#comment-on-the-page-to-ask-for-changes), which anyone who can post in the channel can do.

While a Slack guest is in a channel set to [**Channel only**](/docs/claude-tag/admins/restrict-access#how-channel-only-works), Claude doesn't publish artifacts there.

Artifacts you publish from your own Claude Code sessions work differently: they belong to you, and you control who can open them, with sharing options that depend on your plan and organization settings. See the [Claude Code artifacts documentation](https://code.claude.com/docs/en/artifacts).

## Member access

By default, anyone in a connected Slack workspace can invoke Claude in channels, with or without a Claude account. An Owner can narrow that on the **Advanced** tab of the **Slack** page, which the **Slack** row on the **Channels** tab under **Claude's access** opens:

* **Team plans**: outside [Slack Connect channels](/docs/claude-tag/admins/restrict-access#who-can-use-claude-in-a-slack-connect-channel), **Restrict to your organization** limits Claude to people with a Claude account in your organization
* **Enterprise plans**: **Restrict to roles with Claude Tag access** limits Claude to members whose role grants the **Claude Tag in Slack** capability

See [Restrict who can use Claude](/docs/claude-tag/admins/restrict-access#restrict-who-can-use-claude). The restriction governs DMs as well as channels.

On an Enterprise Grid where no other Claude organization is paired, people from unpaired workspaces can also invoke Claude in a [channel shared with your workspace](/docs/claude-tag/admins/restrict-access#channels-shared-with-an-unpaired-workspace). The restriction applies to them too.

Your Claude organization's [IP allowlist](https://platform.claude.com/docs/en/manage-claude/ip-allowlist) and [tenant restrictions](https://support.claude.com/en/articles/13198485-enforce-network-level-access-control-with-tenant-restrictions), available on the Enterprise plan, don't cover the messages people send Claude in Slack. For the reason, see [Controls that aren't available](/docs/claude-tag/admins/restrict-access#controls-that-aren%E2%80%99t-available).

## Related resources

* [How agent identity works](/docs/claude-tag/concepts/agent-identity): the identity model in full, including DM attribution
* [Data lifecycle and deletion](/docs/claude-tag/concepts/data-lifecycle): what Anthropic stores, how long it's kept, and what each action deletes
* [Restrict where Claude Tag operates](/docs/claude-tag/admins/restrict-access): the controls that exist and the ones that don't
* [Audit Claude Tag activity](/docs/claude-tag/admins/audit): the trails for tracing what it did