# Claude Tag settings map
Source: https://claude.com/docs/claude-tag/concepts/settings-map

Claude Tag settings map: the admin page for access and behavior, the usage page for spend limits, the in-Slack Configure link for channel instructions, and personal connectors for DMs and your own tasks in channels. Claude Managed Agents is configured separately on the Claude Platform.

Claude Tag's settings live on claude.ai, split across a few pages that each own a different kind of setting. Which page you need depends on what you're changing. The table maps each surface to what it controls.

| Surface | Who changes it | What it controls |
| :- | :- | :- |
| [**Organization settings > Claude Tag**](https://claude.ai/admin-settings/claude-tag) | An Owner in your Claude organization, or a [Claude Tag admin](/docs/claude-tag/admins/restrict-access#delegate-claude-tag-administration) on the Enterprise plan | Access, behavior, and restrictions for channels, mostly per [workspace and channel](/docs/claude-tag/concepts/glossary#scope) |
| [Usage page](https://claude.ai/admin-settings/usage/claude-tag) | An admin | Spend limits and each channel's spend against them |
| [Analytics page](https://claude.ai/analytics/claude-tag) | Anyone who can view the Analytics dashboard | Spend trends, projections, and per-channel reports; read-only |
| [**Organization settings > Data and privacy**](https://claude.ai/admin-settings/data-privacy-controls) | On the Enterprise plan, an Owner or a member whose custom role sets **Privacy** to **Can manage** | The [**Retention period for Claude Tag sessions**](/docs/claude-tag/concepts/data-lifecycle#delete-inactive-sessions-automatically) setting |
| The **Configure** link in the footer of any Claude reply in a channel | Channel members (unless an admin restricts editing) and [channel managers](/docs/claude-tag/admins/restrict-access#delegate-channel-setup-to-channel-managers) for their assigned channels | One channel's instructions and whether Claude replies there without an @-mention. Channel managers also set the channel's default model, repositories, connections, and plugins |
| [Your connectors](https://claude.ai/customize/connectors/yours) on your own claude.ai account | You | Which of your personal tools apply in [one-to-one DMs](/docs/claude-tag/concepts/agent-identity#direct-message-channels) and for [your own tasks in a channel](/docs/claude-tag/concepts/personal-connectors) |

Channel memory and routines aren't in the table because you change them by talking to Claude in the channel; see [what anyone can change from the channel](/docs/claude-tag/admins/customize#change-behavior-from-the-channel). Owners can review both on the **Scheduled work** and **Memory** tabs of the [**Activity** page](/docs/claude-tag/admins/audit). Only an Owner can edit or delete memory entries.

## Claude Tag admin settings

Admins configure access, behavior, and restrictions for channels at [`claude.ai/admin-settings/claude-tag`](https://claude.ai/admin-settings/claude-tag). Most settings there apply per scope (a channel, a workspace, or the whole organization), and each scope has its own page on the **Channels** tab under **Claude's access**. A scope without its own setting inherits from its parent, and a channel's setting overrides its workspace's, so two channels can run with different connectors, models, and instructions. Most controls need the Owner role or, on the Enterprise plan, the [**Claude Tag Admin** permission](/docs/claude-tag/admins/restrict-access#delegate-claude-tag-administration); the [permissions table](/docs/claude-tag/admins/restrict-access#permissions-by-role) lists each action and who can take it.

* **Bundles**: the connectors, domains, repositories, plugins, and instructions Claude uses in the workspaces and channels a bundle applies to. The **Claude's connectors** and **Skills and plugins** tabs add a new connector, plugin, or skill. See [Give Claude access](/docs/claude-tag/admins/add-connections).
* **Custom instructions**: standing guidance Claude reads in every session on a scope. See [Add custom instructions](/docs/claude-tag/admins/attach-to-scope#add-custom-instructions).
* **Model**: the model new sessions in a scope start on, set in the **Model** row on the main Claude Tag page for the whole organization and on each workspace's and channel's page. The picker shows the models your organization allows for Claude Code, leaving out any that Claude Tag doesn't support, so it can be missing models you see in Claude Code itself. See [Choose the model for a scope](/docs/claude-tag/admins/customize#choose-the-model-for-a-scope).
* **Auto mode allow rules**: plain sentences that pre-approve actions Claude's permission checker would otherwise flag or stop in a scope's sessions. See [Auto mode allow rules](/docs/claude-tag/admins/customize#auto-mode-allow-rules).
* **Workspace pairing and restrictions**: which Slack workspaces are paired, whether DMs are allowed, guest-channel behavior, which channels Claude can search, who can invoke Claude, whether Claude is on in each scope, and each scope's **Claude Tag version** (some Team plan organizations have a [single on-or-off switch](/docs/claude-tag/admins/workspaces#turn-claude-tag-on-or-off-on-the-team-plan) in place of the per-scope settings). See [Restrict where Claude Tag operates](/docs/claude-tag/admins/restrict-access).
* **Channel name rules**: channel-name patterns that keep Claude out of matching channels, join it automatically to new public ones, or attach a bundle to every matching channel. See [Block or auto-join channels by name](/docs/claude-tag/admins/restrict-access#block-or-auto-join-channels-by-name).
* **Personal connectors**: the topics an Owner adds to the sensitive-content check and, on the Enterprise plan, whether Claude holds every result of a member's connector task for that member's review before posting it. These settings apply to the whole organization rather than per scope, and you reach them on the **Personal connectors** tab under **Claude's access**. See [Admin controls for personal connectors](/docs/claude-tag/concepts/personal-connectors#admin-controls-for-personal-connectors).

## Spend limits and usage

Spend limits live on the usage page at [`claude.ai/admin-settings/usage/claude-tag`](https://claude.ai/admin-settings/usage/claude-tag), separate from Claude Tag admin settings. The usage page holds the organization-wide spend limit, the default spend limit for channels, per-channel limits, and each channel's spend against its limit. If your organization bills through a reseller, this page is not available. See [Set a spend limit](/docs/claude-tag/admins/set-spend-limit) for funding the usage balance and what users see when a limit is reached.

Usage covered by a promotional credit isn't counted on the usage page and shows as \$0.00 there. To see each channel's list-price spend for the current month including covered usage, use the **List price** column of the **Spend by channel** table at [`claude.ai/analytics/claude-tag`](https://claude.ai/analytics/claude-tag).

Spend trends live at [`claude.ai/analytics/claude-tag`](https://claude.ai/analytics/claude-tag), the Claude Tag section of the Analytics dashboard. It shows total and projected spend, spend by channel, and [spend by kind of work](/docs/claude-tag/admins/set-spend-limit#see-spend-by-kind-of-work) for the period you pick, and anyone with permission to view the Analytics dashboard can open it. It has no controls; see [Usage analytics](/docs/claude-tag/admins/restrict-access#usage-analytics).

## The Configure page

Every Claude reply in a channel ends with a footer, and its **Configure** link opens a claude.ai page for that channel; replies in DMs have no Configure link. You can also send [`@Claude !configure`](/docs/claude-tag/users/commands#get-the-link-to-configure-a-channel) in the channel, and Claude replies with a link to the same page.

Anyone in the channel who is also a member of your Claude organization can edit the **Channel instructions** field on that page, unless an admin has [restricted editing to admins](/docs/claude-tag/admins/attach-to-scope#restrict-who-can-set-channel-instructions). **How Claude participates** on the page controls whether Claude replies in the channel without an @-mention. See [Turn automatic replies on or off](/docs/claude-tag/users/when-claude-responds#turn-automatic-replies-on-or-off).

The page's **Tools and access** tab shows the channel's resolved connections and any allowed domains. Members can see those lists but not change them there. The same tab's **Plugins** card lists the channel's plugins, and members can add plugins there unless an admin has restricted editing to admins. A **Scheduled tasks** tab lists the channel's routines with each one's schedule, status, and last run.

The Configure page and the **Channel instructions** field on the channel's page in admin settings write the same instructions, so a change from either place is visible in the other. See [Configure Claude for a channel](/docs/claude-tag/users/good-habits#configure-claude-for-a-channel).

On the Enterprise plan, an Owner can name [channel managers](/docs/claude-tag/admins/restrict-access#delegate-channel-setup-to-channel-managers) for a channel, and so can a [Claude Tag admin](/docs/claude-tag/admins/restrict-access#delegate-claude-tag-administration) whose role also sets **Identity & Access** to **Can manage**. For channel managers, the same page adds editable cards: the channel's default model on the **General** tab, and **GitHub repositories** and **Access bundles** on the **Tools and access** tab.

## Personal connectors on claude.ai

Connectors you add to your own claude.ai account, listed in [your connectors](https://claude.ai/customize/connectors/yours), apply in one-to-one DMs with Claude, because [a DM runs on your own account](/docs/claude-tag/concepts/agent-identity#direct-message-channels). A channel session uses the connections an admin attached to it. Claude can also [use your personal connectors there](/docs/claude-tag/concepts/personal-connectors) for your own tasks, after you allow it. Slack has no connector settings of its own.

See [connectors on claude.ai](/docs/connectors/getting-started) for setting one up, and [the troubleshooting entry](/docs/claude-tag/users/troubleshooting#a-connector-works-on-claude-ai-but-not-in-slack) if a connector you use on claude.ai is missing in Slack.

## Claude Tag versus Claude Managed Agents

[Claude Managed Agents](https://platform.claude.com/docs/en/managed-agents/overview) is a separate product for developers, a pre-built agent harness that runs in managed infrastructure. You configure it on the Claude Platform through the Managed Agents API, and access requires a Claude API key. An agent there is defined by its model, system prompt, tools, MCP servers, and skills. Environments choose where its sessions run (a cloud sandbox, or a self-hosted sandbox on your own infrastructure), and scheduled deployments run it on a cron schedule.

The two products don't share settings. Nothing in Claude Tag admin settings configures a Managed Agent, and an agent defined on the Claude Platform doesn't change how Claude behaves in Slack.

## Related resources

* [Customize Claude Tag](/docs/claude-tag/admins/customize): the layers that shape Claude's behavior in a channel and who sets each one
* [How agent identity works](/docs/claude-tag/concepts/agent-identity): why channels and DMs use different access
* [Set up Claude Tag](/docs/claude-tag/admins/setup-overview): pair a workspace, launch, and give Claude access